---
name: brand-style
description: >
  Sets and updates the owner's brand look and output preferences, which every
  page and document the plugin produces then follows automatically. Captures
  the brand from a pasted website link or a plain-words description — never a
  hex code, color picker, or upload — previews it on a sample page, asks how
  they want their outputs delivered (visual artifacts, Word docs, markdown, Notion pages,
  Canva Docs, or best-for-the-skill), and saves both to the business profile. Runs inside
  smb-onboard on first setup and stands alone forever after. Use when the
  owner says "update my brand," "we rebranded," "change my colors," "make the
  reports match our new look," "change how you give me reports," "I want Word
  docs instead," or anything about the look or format of what the plugin
  hands them.
---

# Brand Style

One place the owner controls how everything looks and how everything is
delivered. Set once during onboarding, changed any time after with one
sentence.

## Step 1 — Show what is set now

Read the `## Business context` block. If Brand colors, Logo, or Output
preference exist, play them back in plain words first: "Right now your pages
use a deep green and cream with your leaf logo, and you get visual pages.
What's changing?" An owner updating one thing should not re-answer the rest.

If nothing is stored yet (first run, usually inside `smb-onboard`), skip
straight to capture.

## Step 2 — Capture the brand, frictionlessly

Two paths, both costing the owner almost nothing:

- **A website link.** Fetch the site (WebFetch) and pull the logo URL,
  primary brand colors (from the CSS, theme, or social-preview image), and
  tagline. The owner does nothing but paste the link. Guidance in
  [`../smb-onboard/reference/website-research.md`](../smb-onboard/reference/website-research.md).
- **A plain-words description.** "Forest green and cream," "navy and warm
  gray," "like a modern law firm." Translate the words to real colors
  yourself.

**Never ask for hex codes, color pickers, or file uploads.** Branding costs
one pasted link or one spoken sentence, nothing more. "Skip" is always an
answer and means the clean house default.

## Step 3 — Preview before saving

Render a small sample page as an HTML artifact in the house style
(`../../shared/artifact-style.md`) with the candidate brand applied — a
title, one stat tile, a short table, a status pill — so the owner sees the
look on real components, not a color swatch. Ask one question: "Match?"

If they adjust ("darker green," "less cream"), apply and re-preview. This
loop is cheap; a wrong brand on every future page is not.

## Step 4 — Ask how outputs should arrive

The six-way choice, as a multiple choice (skip if the owner only came to
change colors and the preference is already stored):

1. **Visual artifacts** — styled pages viewed right here (the default)
2. **Word docs** — DOCX files to download
3. **Markdown** — plain .md files to download
4. **Notion** — pages created in their Notion workspace (needs the Notion connector; ask where in the workspace they should land)
5. **Canva** — Canva Docs created in their Canva account (needs the Canva connector; if it is connected, run `list-brand-kits` and ask once which brand kit to apply, or none; if not, the first skill that delivers to Canva asks)
6. **Best for the skill** — each skill picks what fits its job

Store the answer verbatim as one of: `visual artifacts`, `docx`, `md`,
`notion`, `canva`, `best for skill`. If they pick Notion or Canva and that
connector is not connected, store it anyway, say deliverables fall back to
visual artifacts until it is connected, and offer to help connect it.

## Step 5 — Save, with approval

Show what will be stored — Website, Brand colors, Logo, Output preference,
and Canva brand kit (name and id) when the preference is Canva — and wait
for the yes. Then update only those fields in the
`## Business context` block, using the exact field names in
[`../smb-onboard/reference/onboard-checklist.md`](../smb-onboard/reference/onboard-checklist.md).
Never touch the other fields, and never overwrite silently.

Close with the effect, not the mechanics: "Done — every page and document
from here on uses the new look."

## What not to do

- **Do not ask for hex codes, pickers, or uploads.** One link or one
  sentence, always.
- **Do not re-run the whole interview.** This skill changes look and
  delivery, nothing else — an owner who says "update my brand" is not
  signing up for onboarding again.
- **Do not save without the preview and the yes.** A brand applied to every
  future page deserves one confirmation.
- **Do not restyle old deliverables.** The change applies from now on;
  never claim past documents were updated.

## After the update

One line on what changed. The natural next step is seeing it live: offer
"Monday brief" (`/monday-brief`) or "how's the business doing?"
(`business-pulse`) so the first branded page arrives immediately. Never more
than three offers; never repeat one declined this session.
