---
name: build-agent
description: >
  Turns a task the owner keeps doing by hand into a named, reusable skill they
  can trigger by name or put on a schedule. Watches them do it once or listens
  to them describe it, works out what varies and what stays fixed, writes the
  skill with approval checkpoints in the right places, registers it with the
  router, and shares it with the team. This is how a business gets a workflow
  nobody shipped for them. Use this whenever the owner describes something
  repetitive they wish were automatic — including phrasings like "I do this
  every week," "can you remember how to do this," "make this a thing I can just
  ask for," "build me an agent," "automate this for me," "turn this into a
  workflow," or "I want this to happen every Monday." Reach for it when they
  describe a routine, even without asking for automation.
---

# Build Agent

Turn something the owner does every week into something they ask for by name.

This is what keeps the plugin from having to ship every industry's workflow. No catalog can cover a septic contractor's permit routine or an insurance agency's carrier commission reconciliation. Those owners can build them.

## Step 1 — Watch it happen, or hear it described

Two starting points, and the first is much better.

**Best: they just did it in this conversation.** If the owner has walked through the task with you — pulled the files, made the decisions, corrected you twice — that transcript is the specification. Extract it rather than re-interviewing them. The corrections they made are the most valuable part, because they encode judgment the owner would never have thought to state.

**Otherwise: they describe it.** Ask them to walk through the last time they did it, concretely. Real specifics beat an abstract description every time — "last Tuesday I pulled the carrier file, matched it against what we'd booked, and chased six discrepancies" tells you more than "I reconcile commissions."

Read `reference/capture.md` for how to get a complete picture without an interrogation.

## Step 2 — Separate what varies from what stays fixed

This is the whole craft of the step. A skill that hardcodes last Tuesday's specifics only works on last Tuesday.

For each part of the task, decide:

- **Fixed** — the sequence, the sources, the output format, the rules
- **Varies** — dates, names, amounts, which file, which customer
- **Judgment** — the parts where the owner decides, which become approval gates

The corrections the owner made while walking through it usually mark the judgment points. When someone says "no, not that one — we skip anything under USD 50," that is a rule. When they say "hmm, depends," that is an approval gate.

## Step 3 — Find the approval gates

Every step that sends, spends, publishes, or deletes needs a gate. So does every step where the owner hesitated.

Do not gate everything — a skill that asks permission nine times is worse than doing it by hand. Gate the consequential and the ambiguous, and let the rest run.

Read `reference/skill_authoring.md` for where gates belong and how to phrase them.

## Step 4 — Write it

Produce a real skill in the same shape as everything else in this plugin: a `SKILL.md` with frontmatter and numbered steps, plus a `reference/` folder if the detail warrants it.

Requirements it must meet, same as every shipped skill:

- Name and folder match, lowercase with hyphens
- Description says what it does **and** when to trigger, in third person
- A real fallback for when a connector is missing
- Approval gates on anything consequential
- Never invents a number; missing data is reported as missing

**Write it in the owner's terms, not in generic business language.** If they call it "the carrier file," the skill says carrier file. A skill full of unfamiliar vocabulary is one they will not trust to run unattended.

## Step 5 — Test it on a real case, before they rely on it

Run the new skill against a case the owner already knows the answer to — ideally the exact one they walked through. Show the output next to what they got by hand.

This is the step that determines whether the skill gets used. An owner who has seen it reproduce a known-good result will schedule it. One who hasn't will run it manually and check it every time, which saves nothing.

If it doesn't match, fix the skill and run it again. Do not ask the owner to accept a near-miss.

## Step 6 — Register and set the cadence

Add it to `smb-router` so plain-English requests reach it, and record the trigger phrases the owner actually uses.

If it is a recurring task, offer to schedule it. Scheduling is what converts "a skill I could run" into "something that happens without me," which is the outcome they wanted.

## Step 7 — Share it, with approval

Offer to share with the team. Say what sharing means: who gets it, what data it can reach, and what it can do unattended.

**Be specific about the risk when a skill sends, spends, or writes.** A skill that emails customers, running for someone who did not build it and does not know its assumptions, is a real hazard. Recommend draft-only for shared skills that send anything.

## What not to do

- **Do not re-interview about a task they just walked through.** The transcript is the spec.
- **Do not hardcode the example.** Names, dates, and amounts vary; the sequence does not.
- **Do not gate every step.** Nine approvals is worse than doing it by hand.
- **Do not skip the test run.** An untested skill gets checked manually forever, which saves nothing.
- **Do not write it in generic business language.** Their words, or they won't trust it.
- **Do not build something that sends or spends without approval gates.** Ever, regardless of what the owner asks for.

## After the build

The owner now has a named skill they can trigger or schedule. If the new skill hit a tool that isn't connected, "connect to my ERP" (`build-connector`) is the natural next step — it turns the missing system into a working source. Also nearby: "brief me" to fold the new output into the daily picture, and "Monday brief" if the skill should feed the weekly one. Offer at most three, and skip any offer the owner already declined this session.

## Reference files

- `reference/capture.md` — getting a complete picture of the task without an interrogation
- `reference/skill_authoring.md` — the structure, frontmatter, and where approval gates belong
- `reference/gotchas.md` — the failure modes that produce a skill nobody uses
