---
name: business-pulse
description: >
  Produces a one-page cross-functional business snapshot for SMB owners —
  cash position (the ledger: MYOB, NetSuite, QuickBooks, Xero, or Zoho Books), sales trend
  (PayPal/Square/Stripe), pipeline movement (HubSpot), this week's commitments
  (Calendar), urgent watch-list items (Gmail or M365, Slack), and the single most
  important thing needing attention today.
  Proactively tries every available connector and gracefully scopes to
  whatever is connected — one connector gives a partial pulse; the full stack
  gives the full picture. Trigger when the user asks how the business is
  doing, wants a snapshot, a daily brief, a Friday recap, or says anything
  like "what am I missing" or "catch me up on the business." A start-of-week
  briefing routes to /monday-brief, which runs this skill as its first link.
---

# Business Pulse

One prompt, one page. Pull live data from every connected tool, synthesize it into a single scannable brief, and surface the single most important thing to act on today. Do the work — don't ask the user to help find the data.

## Step 1 — Pull data in parallel

**Dispatch all connector calls in a single parallel batch** — see `reference/data_sources.md` for the exact tool-to-metric mapping. Do not pull serially; latency turns a 30-second skill into a painful wait.

Connectors to attempt simultaneously:

- **QuickBooks** — cash balance, MTD revenue, outstanding receivables, overdue invoices
- **Xero** — same ledger read for Xero shops: cash position, receivables, P&L trend
- **Zoho Books** — same ledger read for Zoho shops: bank balances, invoiced revenue, overdue invoices (no P&L endpoint, so the revenue line is invoiced revenue and says so)
- **PayPal / Square** — 7-day settlements, sales trend, failed/pending transactions
- **Stripe** — settlements and sales trend, failed payments, and any new disputes — a fresh dispute goes straight to the watch list (if connected)
- **Ramp** — company card spend for the week and the account balance, read-only (if connected)
- **Gusto** — next payroll run date and amount, the week's biggest cash commitment (if connected)
- **TikTok Ads** — last week's ad spend, results, and cost per result, so paid spend shows up next to the sales it claims to drive (if connected)
- **Expensify** — last week's card spend and any expenses missing receipts, read-only, so spending surprises surface before the month-end scramble (if connected)
- **HubSpot** — pipeline by stage, deals moved/closed, deals gone cold, new leads
- **Google Calendar** — key meetings, deadlines, events this week and next 7 days
- **Gmail or Microsoft 365** — threads flagged urgent, customer complaints, time-sensitive requests
- **Slack / Teams** — urgent internal signals, threads needing owner attention
- **RingEx Chat** — the same internal-signal read for RingEx shops: urgent team-chat posts needing the owner (if connected)
- **DocuSign** — envelopes sitting unsigned, flagged once they are more than a few days old — money waiting on a signature (if connected)
- **Zoho Desk** — open tickets, escalations (if connected)
- **Shopify** — orders, revenue, sales trend, and fulfillment issues, so a commerce business sees its actual day (if connected)
- **Square** — fulfillment issues (if connected)

If a connector errors or returns no data, record it internally and move on. Never block the pulse on a single bad integration.

**QuickBooks fallback**: if QBO returns an unexpected state (account not connected, sync pending, empty response), mark the Cash section "n/a — QuickBooks unavailable" and proceed. Do not retry or ask the user to reconnect.

**Gmail fallback**: Gmail auth is intermittently flaky. If the call errors, skip the Watch List section silently and note "Gmail unavailable" in the appendix — do not surface an error mid-pulse.

**Nothing connected at all is a supported path, not a failure.** If every connector is unavailable, don't stop and don't tell the owner to go connect things. Ask once, in one short message, for the handful of numbers that carry the pulse:

- Cash in the bank right now, and roughly what it was a week ago
- Anything overdue — invoices owed to them, bills they owe
- Sales this week versus a normal week, even roughly
- Anything already worrying them this week

Build the same one-page pulse from those answers, label the source line "owner-supplied, not pulled," and skip any section they had no number for. If they'd rather not type numbers, point them at the siblings that run off a file export instead — `cash-flow-snapshot` and `report-builder` both take a CSV — and say plainly that gives a partial picture, not the full one.

## Step 2 — Compute metrics

Read `reference/thresholds.md` for red/yellow/green cutoffs. Compute:

- **AR aging** — open QuickBooks invoices grouped by days since due date (0–30, 31–60, 61+)
- **Pipeline coverage** — HubSpot weighted pipeline ÷ monthly revenue target
- **Revenue trend** — this month's QBO revenue vs. prior month (or 7-day PayPal/Square vs. prior 7 days)

Assign a 🟢/🟡/🔴 status to each section. If a source returned nothing, mark the metric "n/a" and note it in the appendix.

## Step 3 — Flag risks proactively

Scan for actionable items. Every risk entry must name a specific record and a next step — "some overdue invoices" is useless; "USD 3,400 from Acme Corp, 47 days overdue, no response since Mar 12" is actionable.

- Ledger invoices past due > 30 days — name customer, amount, days overdue
- HubSpot deals with no activity in 7+ days, or close date in past but still open
- Mail threads marked urgent or containing "escalation," "complaint," "cancel," "refund"
- Failed or pending PayPal/Square/Stripe transactions above the threshold in `reference/thresholds.md` (200 in the business's currency)

## Step 4 — Compose the output

Use the exact template in `reference/output_template.md`. Include only sections where real data exists — omit headers for connectors that weren't available. Adapt depth to context: a casual "how are we doing" gets a fuller report; "quick snapshot before a call" gets a tighter one.

Cross-connector synthesis is where this skill earns its keep. If a Slack message connects to a stalled HubSpot deal, surface that link in the #1 Priority section. Synthesis is what makes the pulse more useful than checking each tool separately.

Writing rules:
- Numbers lead, words follow. Never write "revenue is healthy" — write "USD 43k this month, ▲ 8% MoM" and let the owner judge.
- Every number carries a delta vs. the prior period where available. Absolute snapshots (cash balance) still show WoW delta.
- Names and dollars, not adjectives. "USD 4,200 from Acme, 23 days overdue" beats "some concerning receivables."
- No filler. If a section has nothing worth reporting, write "No material changes" and move on.

## Step 5 — Deliver the pulse page

Alongside the chat pulse — never instead of it — deliver the full pulse per
the owner's stored output preference — never default to a markdown file.
Check the `## Business context` block's `Output preference` (shared style
guide rule, `../../shared/artifact-style.md`):

- **Visual artifact (the default):** render the pulse as an HTML page in the
  house style. Cash balance, MTD revenue, and weighted pipeline are stat tiles
  with their deltas as context lines; each section's 🟢/🟡/🔴 becomes a status
  pill (good, warn, critical); the watch-list risks are a table with
  tabular-nums amount columns; the #1 Priority gets its own panel at the top;
  unavailable connectors go in one quiet appendix line.
- **docx / md / notion / canva preference:** deliver the same content in that
  form — a DOCX or markdown file, a Notion page created via the connector
  (named destination, never overwriting), or a Canva Doc created via the Canva
  connector (a new design each run, named with the date; tables become
  lists); fall back to the visual artifact if Notion or Canva is not
  connected — and say that is why.
- **Best for skill:** use the visual artifact — a pulse is scanned, not filed.

## Step 6 — Export and share (once)

After presenting the pulse, offer once:
- "Want me to save this as a file?" (use Files connector if available — this means a copy in their drive, not a second HTML download beside the artifact)
- "Should I post this to your Slack?" (only if Slack is connected and the user confirms — Slack write requires explicit approval)

If they say yes, do it. If they say no or don't respond, move on — don't ask again.

## After the run

Close with one line on what the pulse covered, then the single most relevant
next step and at most two others nearby:

- If cash or AR flagged red: "who owes me money" runs `invoice-chase`.
- If growth questions dominate: "is my marketing working" runs `growth-pulse`.
- To make this recurring: "Monday brief" runs `/monday-brief` every week.

Max three offers. Never repeat an offer the owner declined this session.

## Scope variants

The owner may ask for a narrower cut:

- **"Just cash" / "financial check"** → only Cash & Finance + AR-related risks
- **"Pipeline only" / "deals check"** → only Pipeline section + stalled-deal risks
- **"Watch list" / "anything urgent"** → only Watch List + all risks, no metric sections
- **"Quick snapshot before a call"** → TL;DR + #1 Priority only, no full sections

## What not to do

- **Do not ask permission before pulling data.** If the skill was invoked, run it. Asking "should I check QuickBooks?" defeats the whole point.
- **Do not invent or estimate numbers.** If a source returned nothing, say "n/a" explicitly. Never fill a gap with guesswork.
- **Do not skip the delta.** A number without a comparison is a missed insight. If there's no prior-period baseline, say "(no prior baseline)" rather than omitting the field.
- **Do not surface connector errors mid-pulse.** Log them to the appendix. The pulse leads with what was delivered.
- **Do not trust a QuickBooks summary object.** Expenses, margin, and AP aging buckets come from the rows or the detail call (`../../shared/quickbooks-report-traps.md`).

## More sources, and scheduled presets

Read `reference/v2_sources.md` for the mapping:

- **Shopify** — orders, revenue, and fulfillment status, so a commerce business sees its actual day in the pulse
- **Any ledger** — MYOB, NetSuite, QuickBooks, Xero, or Zoho Books feed the Cash & Finance section; they are peers (`../../shared/connector-neutrality.md`). With two connected, the owner names one as the source of record for totals

The pulse still builds from whatever is connected and degrades gracefully — one connector gives a partial pulse, the full stack gives the full picture.

### Scheduled presets

This skill is schedulable, and the preset decides the shape:

| Preset | When | Shape |
|---|---|---|
| Monday | Start of week | Full pulse, forward-looking. What's coming and what needs attention |
| Friday | End of week | Recap. What moved, what closed, what slipped |

Scheduling is a property of this skill, not a reason for a separate command.

Offer a cadence once, after a pulse the owner found useful. Don't ask twice.

## Reference files

- `reference/data_sources.md` — exact connector tool → metric mapping with fallbacks
- `reference/thresholds.md` — 🟢/🟡/🔴 cutoffs, tunable per owner
- `reference/output_template.md` — exact markdown structure; do not deviate
- `reference/gotchas.md` — known failure modes (QB states, Gmail auth, Slack write)

## Using a tool that isn't listed

The connectors named in this skill are the tested paths, not a wall. If the owner wants this flow to use a tool that isn't connected or listed, offer `build-connector` — it checks the connector directory first and connects through Zapier otherwise, never hand-building against a raw API. Once the connection exists, the tool joins this skill like any other optional connector, under the same approval gates.
