---
name: call-list
description: Builds today's call list. Runs lead-triage to rank the top-5 leads most worth calling, supplies talking points from email history, blocks time on the calendar, and drafts follow-up messages. Trigger on "call list," "who am I calling today," "top five to call today," or "block time for calls." An owner who wants leads scored or ranked with no calendar blocks routes to lead-triage directly. Accepts optional count and date arguments.
---

Run the lead prioritization. Scan the pipeline, rank by urgency and opportunity, pull relevant email context, and get the owner ready to make calls.

Parse arguments:
- `--n` (default: `5`) — number of leads to surface (1–10)
- `--date` (default: today) — date to build the call list for (`YYYY-MM-DD`)

## Step 1 — Pipeline scan (lead-triage)

Run the `lead-triage` skill workflow for the pull and the scoring — it owns the HubSpot field list, the four-dimension model, the note-body urgency fetch, the flat-score guard, and the enrichment leg (with Apollo or Clay connected, company fit for leads that have no company on file — metered, so lead-triage asks once about the credit cost; pass that question through to the owner rather than answering it). Do not rebuild any of that here. Then pull email threads from Mail for each surviving lead (last 3 emails per contact) for the talking points.

## Step 2 — Rank and select top N

Take lead-triage's ranking and select the top `--n` — always exactly `--n` when that many leads exist, regardless of pipeline size. For ties, prefer leads with unanswered inbound signals. If lead-triage reports flat scores, present its CRM-fact ladder order instead and say so.

For each selected lead, produce a call card:

```
{Rank}. {Contact Name} — {Company}
Deal: {currency code} {amount} | Stage: {stage} | Last contact: {X days ago}
Signal: {most recent activity}

TALKING POINTS
• {point from email/deal context}
• {point from email/deal context}
• {open question to ask}

GOAL FOR THIS CALL: {one sentence — advance to next stage / re-engage / close}
```

## Step 3 — Calendar block

For each lead on the list, offer to block 20 minutes on the owner's calendar for the target date.

Show the proposed calendar entries:
```
{time slot} — Call: {Contact Name} ({Company})
```

Wait for owner to confirm which calls to block before creating calendar events.

## Step 4 — Draft follow-ups

For any lead that has an unanswered email older than 3 days, draft a brief follow-up:
```
Subject: Re: {thread subject}

Hi {first name},

{One sentence referencing prior conversation}. {One sentence with a clear next step or question}.

{Sign-off}
```

## Connector failures

If HubSpot is unreachable, stop and tell the owner — lead scoring requires CRM data. If Mail is unreachable, skip the email-context pull in Step 1 and the follow-up drafts in Step 4, and note "Mail not connected — email context and follow-up drafts skipped" in output; calendar blocking in Step 3 still runs. If Google Calendar is unreachable, skip calendar blocking and note it. If the lead-data connector is unreachable or the owner declines the enrichment spend, company fit stays flat for leads with no company on file — say so in the output rather than presenting the order as fit-ranked.

## Approval gates

- **Never send emails automatically.** Present drafts for owner approval only.
- **Never create calendar blocks without owner confirmation** — show the proposed list first.
- **Never update HubSpot deal stages automatically.**

## Output

Present the ranked call list with talk tracks. Then show proposed calendar blocks and ask for confirmation. Then show follow-up drafts and ask which to send.

Alongside the chat summary — never replacing it — render the list as a CALL SHEET artifact using the house style (`../../shared/artifact-style.md`): something the owner prints and works from while dialing. Print-friendly rows, one per lead, each with the call goal and two or three short talking points, plus a blank outcome line to scribble on. This is a work sheet, not a dashboard — no stat tiles, no charts.

## Closing offer

Close with one line on what got built, then the single most relevant next step with its trigger phrase — usually "write this outreach" (`outreach-composer`) for the leads that need email instead of a call. Up to two others: "fill my funnel" (`/grow-pipeline`) or "update the CRM" (`crm-autopilot`). Max three, and skip anything the owner declined earlier this session.

## Using a tool that isn't listed

The connectors named in this skill are the tested paths, not a wall. If the owner wants this flow to use a tool that isn't connected or listed, offer `build-connector` — it checks the connector directory first and connects through Zapier otherwise, never hand-building against a raw API. Once the connection exists, the tool joins this skill like any other optional connector, under the same approval gates.
