---
name: canva-creator
description: >
  Takes an approved content brief and executes a campaign end-to-end: builds
  the posting calendar, generates Canva designs for social posts, drafts
  caption and email copy, and stages social sends in HubSpot. Canva is used
  for social posts only (Instagram, Facebook, X, LinkedIn) — email content
  is drafted as plain text and surfaced inline for the owner to send from
  their own tool. Every step requires explicit owner approval. This is the
  one-shot campaign executor: a finished brief goes in, a complete campaign
  comes out. Use when the owner hands off an approved brief or points at one
  — "run this brief," "execute the campaign," "turn this brief into posts,"
  "build the campaign from the plan we approved." For day-to-day posting with
  no brief — "I need to post more," "what should we post" — use
  social-content-engine instead; it owns the standing calendar.
---

# Canva Creator

## Scope

This skill handles a campaign in five sequential stages, each gated by owner
approval:

```
brief → calendar → asset inventory → Canva designs → copy → HubSpot staging
```

| Path | Channels | What this skill produces |
|------|----------|--------------------------|
| Canva (social) | Instagram, Facebook, X/Twitter, LinkedIn | Canva design + caption + scheduled HubSpot post |
| Text-only | Email (newsletter, marketing, drip) | Subject + preheader + body, surfaced inline for the owner to send |

**Canva is not used for email rows under any circumstance** — no templates,
no autofill, no design copies, no asset uploads, no exports. Email
graphics are out of scope for this skill because email-template
autofill produces placeholder graphics when image slots exceed available
photos, and variation thumbnails fail to render in chat previews. If the
owner asks for a Canva email design, see `reference/gotchas.md` for the
redirect language.

---

## Pre-flight

Before Stage 1, confirm:

1. **Brief.** The user has referenced or pasted an approved brief. If not:
   "I'll need the content brief before I can build the campaign. Do you
   have one from the content-strategy skill, or would you like to write
   one now?"

2. **Canva tier.** Pro/Teams require manual template selection from the
   user's library (no autofill API). Enterprise can autofill from brand
   templates.

3. **HubSpot tier.** Social staging requires Marketing Hub Professional.
   Starter or Free → skip Stage 5 and export a CSV instead
   (see [reference/hubspot-staging.md](reference/hubspot-staging.md)).

4. **Brand assets.** If a storefront is connected (Shopify or Square —
   peers, `../../shared/connector-neutrality.md`), read the product list
   first: titles, image URLs, and prices for every product the brief names.
   Read only — nothing is uploaded to Canva until Stage 2 step 5, and then
   only the images the approved calendar's slots need. That list is the
   starting photo inventory; ask only about products the store has no
   image for. The pull rules — which fields, the price-claim rule — are in
   [../social-content-engine/reference/shopify-assets.md](../social-content-engine/reference/shopify-assets.md)
   (written for Shopify; Square's catalog images follow the same steps
   from the tool inventory). With no storefront,
   confirm the path to product photos on disk or that the brand kit is
   live in Canva.

5. **Generation budget.** Estimate the campaign's Canva volume and surface
   it before Stage 1 begins. Default is 3 candidates per Canva-bound row;
   each design costs ~5 API calls (autofill + export + polling).

   ```
   Generation budget for this campaign:
     Canva (social) rows: 8
     Candidates per row:  3   (default — say "single candidate" to use 1)
     Total designs:       24
     API calls (approx):  ~120  (autofill + export + polling)

   Canva limit: 100 requests/minute. This will take ~2-3 minutes of
   generation, well within your tier limits. Proceed?
   ```

   If the projected total designs exceeds 30, recommend single-candidate
   mode upfront — large campaigns run out of headroom fast. The owner can
   override the default to 1, 2, or 3 candidates per row before Stage 1
   starts. Lock the chosen value for the entire session.

---

## Workflow

### Stage 1 — Posting calendar

Pull from the brief: content themes, channels, cadence, hard dates
(launches, sales, holidays).

Build a calendar table with a `Path` column that routes every row to either
Canva or text-only drafting:

| Date | Channel | Path | Theme | Asset type | Caption/Subject angle |
|------|---------|------|-------|------------|-----------------------|
| Jun 2 | Instagram feed | Canva (social) | Linen launch | Square post | "finally, a dress…" |
| Jun 5 | Email | Text-only | Linen launch | Email body | "Linen that actually breathes" |

Tag every email-channel row as `Text-only` before presenting. Cap at 30
days unless the brief specifies otherwise. Flag scheduling conflicts (two
posts same day for the same product) up front.

**Checkpoint 1.** Present the calendar. Ask: "Does this match the plan?
Any dates to shift, channels to add, or themes to swap?" Iterate until
approved, then restate the split out loud — "N rows go through Canva, M
rows go through text-only drafting" — before moving on. Catching a
miscategorization here is free; catching it after generating designs
isn't.

---

### Stage 2 — Asset inventory (Canva rows only)

Email rows skip this stage entirely. For each `Canva (social)` row, build
a manifest of what the template needs and what's already available.

1. **Enumerate every image slot by name.** Square Instagram posts usually
   have 1-2 image slots; carousels and product grids can have 5+. List
   them individually (`Header_Image`, `Product1_Image`, `Product2_Image`,
   …) — never roll them up as "product images."
   - Enterprise: read field names from `dataset[].label` on the brand
     template (`GET /v1/brand-templates/{id}`).
   - Pro/Teams: count every distinct image rectangle in the template.

2. **Inventory available assets.** Text content from the brief (product
   names, offer copy, taglines, pricing), product image URLs read from the
   connected storefront at pre-flight (uploaded in step 5, only for the
   slots the gap table needs, and recorded by `asset.id` then), product
   photos already uploaded to Canva (`GET /v1/assets`) or on the owner's
   disk, brand kit colors and fonts (Enterprise). A price in a caption
   comes from the storefront's returned value or the brief, never from
   memory.

3. **Build the slot-by-slot gap table.** One row per slot per design — not
   per design.

   | Date | Slot name | Slot kind | Available asset | Status |
   |------|-----------|-----------|-----------------|--------|
   | Jun 2 | Hero_Image | image | bloom_summer.jpg → asset_id pending | upload |
   | Jun 2 | Headline | text | "Summer linen, finally" | ready |
   | Jun 9 | Product1_Image | image | — | **MISSING** |

4. **Resolve slot/asset mismatches with the owner.** If the template has
   more image slots than the brief provides photos, pause and ask:

   ```
   The "Summer Carousel" template has 5 image slots. The brief gave me 1
   photo (bloom_summer.jpg). How should I fill the other 4?

     1. Reuse the same photo across all 5 slots
     2. You send me 4 more photos (file paths)
     3. Pick a simpler template with fewer slots
   ```

   No generation calls until the owner picks. Generating with empty slots
   produces designs full of Canva's default landscape placeholders.

5. **Upload missing photos and capture verified asset IDs.** Upload via
   `POST /v1/asset-uploads`, then poll `GET /v1/asset-uploads/{job_id}`
   until `status == "success"`. Record `asset.id` from the response — this
   is the only value that works in an autofill image field. Passing an
   empty string, a URL, a file path, or a stale ID silently renders
   Canva's stock landscape graphic instead of the photo.

6. **Confirm the manifest.** Show the owner the completed slot-by-slot
   table with every slot resolved and every image `asset.id` confirmed.
   This is the last stop before Canva API calls.

---

### Stage 3 — Canva design generation

Before any Canva API call, re-read the calendar and drop any row whose
`Path` is not `Canva (social)`. Email rows do not pass through this
stage.

Generate designs **one calendar row at a time**, with 3 candidates per row
(or the value chosen at pre-flight). Each row follows the same loop:
generate candidates → verify → export → visually check → retry failures
→ present → wait for owner pick → next row. Pause 30 seconds between
rows. This caps the burst at 3 generations + 3 exports per ~30s — well
under Canva's 100 req/min rate limit. Do not parallelize multiple rows;
one row at a time is the protection that keeps the owner from hitting
quota mid-campaign.

**Polling cadence.** Poll job status every 3-5 seconds, not faster.
Tighter intervals burn quota without speeding up completion.

**Preview URLs — only one type is safe to embed.** Autofill responses
return `design.canva.ai` thumbnails that expire within minutes; embedding
them as markdown images produces broken "Show Image" placeholders.
Permanent export URLs (`export-download.canva.com` or the `export-design`
MCP tool) do not expire. Native Cowork carousels render the autofill
result directly using the connector's authenticated session — let them
render on their own, don't re-embed.

#### Row loop

1. **Resolve template.** (Once per session — same template across rows
   unless the calendar mixes asset types.)
   - Enterprise: `GET /v1/brand-templates` filtered by asset type.
   - Pro/Teams: `GET /v1/designs?ownership=any&query={template name}`,
     surface top 3 to the owner, confirm one before generating.

2. **Generate the row's candidates in parallel.** Fire the row's 3
   candidates simultaneously (or N from pre-flight).
   - Enterprise: `POST /v1/autofills` per candidate with the template ID
     and field values. Poll all jobs concurrently.
   - Pro/Teams: `POST /v1/designs` to create copies. Describe the text and
     image edits the owner applies in Canva; collect design IDs back.

3. **Verify job status.** For each candidate, confirm
   `GET /autofills/{job_id}` returned `status == "success"` and
   `result.design.id` is present. Handle errors per-design:
   - `JOB_FAILED` → read `job.error.message`, fix the field values or
     asset IDs, retry once.
   - `RATE_LIMIT_EXCEEDED` (first hit this session) → wait 60s, retry
     that one candidate once. This handles transient spikes.
   - `RATE_LIMIT_EXCEEDED` (second hit this session) **or** any
     `quota_exceeded` / daily-cap error → stop generation immediately.
     Do not retry. Surface progress and ask:

     ```
     Canva is rate-limiting the campaign. Status so far:
       ✓ Generated:  Posts 1-4 (12 designs)
       ⏸ Remaining:  Posts 5-8 (12 designs not yet generated)

     How should I proceed?
       1. Switch to 1 candidate per remaining row (4 designs total) — finishes now
       2. Pause campaign — resume in 60 minutes when quota refills
       3. Stop generation — work with what we have, move to captions
     ```

     Wait for the owner's choice. Do not loop on retry.

4. **Export each successful candidate to a permanent PNG.** Fire the
   row's exports in parallel.
   - REST: `POST /v1/exports` with `format.type: "png"`, poll
     `GET /v1/exports/{job_id}` until success, capture `urls[0]`.
   - Canva MCP: `export-design` with the design ID.

   These permanent URLs are what get embedded in previews and attached to
   the HubSpot post later. The autofill response thumbnail is never used
   downstream.

5. **Visually verify each export.** Look at the image and reject any of
   these — they all indicate an unfilled slot or wrong asset:
   - Generic landscape with clouds and green hills (Canva's default
     placeholder)
   - Solid gray rectangles where a photo should be
   - Lorem-ipsum or template-default text
   - Subject that doesn't match the brief (wrong product, wrong brand)

   If a candidate fails verification: re-check the manifest for the
   affected slot, fix the `asset.id`, regenerate that single candidate,
   re-export, re-verify.

6. **Retry per-candidate on partial failure.** If 1 of N candidates in
   the row failed at Step 3 or 5, regenerate just that one — don't redo
   the whole row and don't present a partial broken carousel. If the
   second attempt also fails:

   ```
   The third candidate for the Jun 9 post keeps failing — Canva returned
   [error / rendered placeholder]. How should I proceed?

     1. Skip it — present the other 2 and move on
     2. Swap to a simpler template for just this candidate
     3. Try once more with a different photo
   ```

7. **Present the row's candidates.** Let the native Cowork carousel
   render the autofill tool result. Below it, add a text prompt:

   ```
   Jun 9 candidates are ready — scroll through the carousel above.
   Which one should I use for the Jun 9 post?
   ```

   If the carousel doesn't render or one position is broken, embed the
   permanent export PNG URLs from Step 4 instead. Final fallback: link to
   the design's Canva edit URL (`https://www.canva.com/d/{design_id}`).
   Never re-embed `design.canva.ai` URLs.

8. **Pause 30 seconds, then move to the next row.**

**Checkpoint 2.** Satisfied once the owner has picked one design per
calendar row. If they want a regenerate, regenerate only that one
candidate.

---

### Stage 4 — Copy drafting

For each calendar row, draft the copy. Social rows get a caption; email
rows get a full email.

**Social captions** — Instagram, Facebook, X, LinkedIn:

- Length: channel-appropriate (Instagram ≤ 2,200 chars; Facebook ≤ 500
  recommended; X ≤ 280).
- Structure: hook → one product benefit → CTA → 3-5 hashtags (not 30).
- Voice: match the brief's tone markers. If the brief says "casual and
  friendly," don't write corporate copy.
- No filler. No "Exciting news!" or "We're thrilled to announce." Open
  with the value.

**Email content** — Claude writes the entire email; no Canva:

- Subject: ≤ 50 chars, specific, no clickbait. "Spring projects are
  booking up" beats "Don't miss out!"
- Preheader: ≤ 90 chars, complements the subject without repeating it.
- Body: plain prose, 100-250 words. Opening line that earns the read →
  1-2 paragraphs of substance → single clear CTA → sign-off.
- Voice: same tone markers as social. Owners want their emails to sound
  like them, not like a templated newsletter.
- No image references. Don't write "see image above." If the owner wants
  visuals, they add them in their email tool.
- One CTA per email. Pick the most important action and lead with it.

Present captions inline below each social row. Present full emails
inline below each email row:

```
Subject: <subject line>
Preheader: <preheader text>

<body text>
```

For worked examples, see
[reference/examples/boutique-brief-campaign.md](reference/examples/boutique-brief-campaign.md).

**Checkpoint 3.** "Any captions or emails to rewrite? Flag the date and
what to change." Iterate until approved.

---

### Stage 5 — HubSpot staging + email handoff

Stage social posts in HubSpot. Email content is not staged — it's
surfaced inline for the owner to copy into their email tool. For API
field reference, see
[reference/hubspot-staging.md](reference/hubspot-staging.md).

1. **Create the campaign.** `POST /marketing/v3/campaigns` with the
   campaign name and start/end dates from the calendar.

2. **Stage each social post.** `POST` to the HubSpot Social API per
   `Canva (social)` row:
   - `channel`: map calendar channel to HubSpot account ID
   - `scheduledAt`: ISO 8601 datetime — confirm it's in the future before
     calling
   - `content.body`: approved caption
   - `attachments`: permanent Canva export PNG URL from Stage 3
   - `status`: `SCHEDULED` (never `PUBLISHED`)

3. **Confirm the queue.** Call
   `GET /marketing/v3/social/posts?status=SCHEDULED`, surface the list,
   provide a direct link to the HubSpot campaign view.

4. **Surface email content for handoff.** For each email row, present the
   approved subject + preheader + body inline, grouped by send date. The
   owner copies these into their email tool (HubSpot Marketing Email,
   Mailchimp, Gmail or M365).

**Final checkpoint.**

```
Your social posts are scheduled in HubSpot: [link]
They'll go out as scheduled — you can cancel or edit any post in HubSpot.

Email content is drafted below — copy each into your email tool when
you're ready to send:

  Jun 5 — "Spring projects are booking up"
  Jul 15 — "Summer maintenance windows are filling"

Anything to change before we're done?
```

Alongside that summary — never replacing it — render the campaign as an
HTML artifact per the house style (`../../shared/artifact-style.md`): the
posting calendar as a table, a per-channel status pill on each row
(scheduled / drafted / handoff), and a staged-post panel per row with the
approved caption or email copy and its export PNG link.

**Closing offer.** One line on what the campaign now contains, then the
single most relevant next step with its trigger phrase — usually "is my
marketing working?" (`growth-pulse`) once posts start going out. Up to
two others: "make the content" (`social-content-engine`) for the standing
calendar, or "my ads" (`ad-manager`). Max three; never re-offer something
the owner declined this session.

---

## Approval gates

- **No Canva calls for email rows.** Re-check the `Path` column before
  every API call.
- **No publishing.** Every HubSpot post is staged as `SCHEDULED`; the
  owner controls go-live.
- **Always surface the generation budget at pre-flight.** Owner sees the
  total design count and approves before Stage 1 begins.
- **One row at a time in Stage 3.** Candidates within a row fire in
  parallel, but rows are sequential with a 30s gap — this is the quota
  protection.
- **On the second quota error, pause and ask.** Never loop on retry.
- **Always export to a permanent PNG before presenting.** Job success
  doesn't mean the design rendered correctly.
- **Never embed `design.canva.ai` URLs in messages.** They expire.
- **Never regenerate the whole row when one candidate fails.**
  Per-candidate retry only.
- **Never auto-select a template for Pro/Teams users.** Always confirm.
- **Never skip slot-by-slot inventory.** Multi-slot templates render
  placeholder landscapes when any slot is empty.
- **Never skip Checkpoint 1.** Generating before the calendar is approved
  is the largest source of wasted work in this skill.

---

## Reference

- [reference/canva-api.md](reference/canva-api.md) — Canva Connect API
  endpoints, asset upload, export formats, MCP equivalents
- [reference/hubspot-staging.md](reference/hubspot-staging.md) — HubSpot
  Social API and CSV fallback for non-Pro tiers
- [reference/gotchas.md](reference/gotchas.md) — Good / Bad patterns for
  common failure modes
- [reference/examples/boutique-brief-campaign.md](reference/examples/boutique-brief-campaign.md)
  — full worked examples (single-slot social, multi-slot template)

## Using a tool that isn't listed

The connectors named in this skill are the tested paths, not a wall. If the owner wants this flow to use a tool that isn't connected or listed, offer `build-connector` — it checks the connector directory first and connects through Zapier otherwise, never hand-building against a raw API. Once the connection exists, the tool joins this skill like any other optional connector, under the same approval gates.
