# Worked Example: Retail Boutique Brief → Campaign

**Business:** Bloom & Thread — women's clothing boutique, Charleston SC  
**Canva tier:** Teams (no Enterprise)  
**HubSpot tier:** Marketing Hub Professional  
**Brief source:** content-strategy skill output (approved by owner)

---

## Input: Approved brief (summary)

```
Push hard: Linen summer dresses (top seller, trending +22% MoM)
Hold steady: Accessories
Seasonal opportunity: Back-to-school transition (Aug 15 pivot)
Offer: Buy 2 dresses, get 1 accessory free (runs June 1–July 31)
Channels: Instagram feed, Instagram story, Facebook feed
Cadence: 3× per week, Mon/Wed/Fri, 10 AM ET
Voice: Warm, conversational, light humor. No corporate copy.
```

---

## Stage 1: Posting calendar (presented for approval)

| Date | Channel | Theme | Asset type | Caption angle |
|------|---------|-------|------------|---------------|
| Jun 2 | Instagram feed | Linen dresses launch | Square post | Product intro — "finally, a dress you can wear to both places" |
| Jun 4 | Facebook feed | Linen dresses | Landscape post | Social proof — "our most-reached-for item this spring" |
| Jun 6 | Instagram story | Buy 2 get 1 offer | Story (16:9) | Offer urgency — swipe up |
| Jun 9 | Instagram feed | Linen styling tip | Square post | Education — "3 ways to style the linen midi" |
| Jun 11 | Facebook feed | Behind the scenes | Landscape post | Brand story — how they're made |
| Jun 13 | Instagram story | Weekend outfit inspo | Story (16:9) | Lifestyle — "your Saturday, sorted" |
| … | … | … | … | … |

*Owner approved — "move Jun 11 to Jun 12, I'm posting about the sale that day. Otherwise great."*  
*(Calendar updated; proceeding to Stage 2.)*

---

## Stage 2: Canva asset generation (Pro/Teams path)

**Template selection exchange:**

```
Claude: I found 3 square-post templates in your Canva library:
  1. Boutique Square - Cream  (last edited Apr 2026)
  2. Summer Promo - Sand      (last edited Mar 2026)
  3. Product Feature Bold     (last edited Feb 2026)
  Which should I use for the feed posts?

Owner: The cream one, #1.

Claude: Got it. I'll use "Boutique Square - Cream" for all feed posts.
        Creating design shells now — I'll give you the links to fill in
        the product photos and text in Canva, then come back so I can export.
```

*[Designs created; owner fills in Canva; returns design IDs]*

**Export output:**
```
Exporting previews...
✓ Jun 2 feed post    → https://canva.com/export/abc123.png
✓ Jun 4 Facebook     → https://canva.com/export/def456.png
✓ Jun 6 story        → https://canva.com/export/ghi789.png
[…]
```

*Owner: "These look great. Go ahead."*

---

## Stage 3: Caption drafts

**Jun 2 — Instagram feed (linen dresses launch)**
```
Finally, a dress you can wear to the farmer's market *and* to dinner. 🌿

Our linen midi just landed and it's already our most-requested piece this
summer. Breathable, effortless, and yes — it has pockets.

Grab yours before the sizes go → link in bio.

#LinenDress #CharlestonStyle #SummerFashion #BloomAndThread
```

**Jun 4 — Facebook feed (social proof)**
```
"I've worn it four times this week and I'm not even sorry."

That's a real review from a real customer about our linen midi. Between
you and us, we're not surprised. Shop the collection at the link below.
```

**Jun 6 — Instagram story (offer)**
```
👗 Buy 2 dresses → get 1 accessory FREE

Offer runs June 1–July 31. Don't sleep on it.

Swipe up to shop →
```

*Owner approved with one change: "Jun 4 caption — add the price at the end. 'USD 88, link below.'"*  
*Caption updated.*

---

## Stage 4: HubSpot staging

**Campaign created:**
```
Campaign: "Bloom & Thread — Summer Linen 2026"
Start: Jun 2, 2026 | End: Jul 31, 2026
Campaign ID: 8a72c1f4...
```

**Scheduled queue (first 3):**

| Scheduled | Channel | Caption preview | Status |
|-----------|---------|-----------------|--------|
| Jun 2, 10:00 AM ET | Instagram | "Finally, a dress you can wear…" | SCHEDULED |
| Jun 4, 10:00 AM ET | Facebook | '"I've worn it four times…"' | SCHEDULED |
| Jun 6, 10:00 AM ET | Instagram Story | "Buy 2 dresses → get 1 accessory FREE…" | SCHEDULED |

**Final message to owner:**
```
Your campaign is staged in HubSpot:
https://app.hubspot.com/content/12345/social/campaigns/8a72c1f4

Posts will publish automatically on schedule. You can cancel or edit
any post in HubSpot before it goes out. Anything to change before we're done?
```

---

## Email content example (text-only — no Canva)

Email rows skip Canva entirely. Claude writes the email subject, preheader,
and body as plain prose in Stage 3, and the owner copies the content into
their email tool when they're ready to send.

**Calendar row:**

| Date | Channel | Theme | Asset type | Angle |
|------|---------|-------|------------|-------|
| Jun 5 | Email | Summer linen launch | Email (text) | Hero customer benefit + offer |

**Stage 3 output (inline, no Canva involved):**

```
Subject: Linen that actually breathes
Preheader: New summer styles in — plus a small gift if you grab two.

The first batch of linen midis just hit the floor. They're the kind of
dress you can wear to brunch, to a wedding, or to the school pickup line
without feeling like you've made a wardrobe decision.

A few things worth knowing:
  • Sizes XS–XL, four colorways
  • Pockets (real ones)
  • Buy 2 dresses through July 31 and we'll throw in a free accessory

Stop by 412 King Street this weekend, or shop online below.

Shop the linen collection →

— Maya
Bloom & Thread
```

**Stage 4 handoff:**

```
Your social posts are scheduled in HubSpot: [link]

Email content for June 5 is drafted above — copy it into your email tool
when you're ready to send. We don't stage emails directly; that lets you
preview the formatting in your sending platform first.
```
