# Gotchas

Common failure modes for the canva-creator skill.

---

## Gotcha: Generating ANY Canva design for an email row

**Why it matters:** Canva is out of scope for the email path entirely.
Canva email-template autofill produces placeholder graphics (stock
landscapes, blank rectangles) in service-grid tiles, and variation
thumbnails fail to render in chat. Emails are text-only
from this skill, period. Generating a Canva email design — even one —
breaks that rule.

### ✗ Bad

```
Calendar has 6 social rows + 2 email rows.
→ Stage 2 generates 6 social designs + 2 email designs.
→ Email designs ship with placeholder service tiles.
```

Or any variation: "I'll generate the email template just to give you a
visual reference," "I found an email template that might work, want to
preview it?", "Here's a Canva design for the Jun 5 email…" — all
forbidden.

### ✓ Good

```
Stage 1: Calendar built with Path column.
  - 6 rows tagged Canva (social)
  - 2 rows tagged Text-only (no Canva)
Stage 2: Generates exactly 6 Canva designs. Email rows are not passed
         to any Canva endpoint.
Stage 3: Drafts 6 social captions + 2 full emails (subject + preheader +
         body) as plain text.
Stage 4: Stages 6 social posts in HubSpot. Surfaces 2 emails inline for
         owner to copy into their email tool.
```

If the owner explicitly asks for a Canva email design ("can you make me
a Canva version of the Jun 5 email?"), redirect: "This skill keeps emails
as text-only because the Canva email path produces placeholder graphics.
If you want a Canva-designed email, build it directly in Canva and I can
help you write the copy here."

---

## Gotcha: Generating without a budget plan

**Why it matters:** Canva caps API usage at 100 requests/minute per token,
and each design costs ~5 calls (autofill + export + polling). A 10-row
campaign with 4 candidates per row generates 40 designs and ~200 API
calls — and the math gets worse with parallelism. Without a pre-flight
budget, the owner hits quota mid-campaign with no clear recovery path
and four already-generated posts sitting unused.

### ✗ Bad

```
Calendar approved → immediately fire 4 candidates × 8 rows in parallel
→ ~160 API calls in 90 seconds → RATE_LIMIT_EXCEEDED on post 5 → loop
on retry → owner blocked.
```

### ✓ Good

```
Pre-flight: "8 Canva rows × 3 candidates = 24 designs, ~120 API calls.
Proceed at default 3 candidates per row?"

Stage 3: row 1's 3 candidates fire in parallel → 30s pause → row 2 →
30s pause → row 3 → … finishes at ~12 designs/minute, well under the
quota.

If quota does hit anyway: stop, surface progress, ask the owner
whether to drop to single candidates, pause an hour, or move to
captions with what's done.
```

---

## Gotcha: Skipping Checkpoint 1 (calendar approval) before generating assets

**Why it matters:** Generating 10+ Canva designs takes API calls, time, and
user attention. If the calendar has the wrong dates, wrong channels, or the
owner changes their mind about a theme, all that work is discarded. The
calendar checkpoint is the cheapest place to catch misalignment.

### ✗ Bad

Receive the brief → immediately start calling `POST /autofills` for all 12
posts → present designs before the owner has agreed on the schedule.

Owner: "Oh wait, I didn't want any posts the week of the 15th, I'm traveling."

### ✓ Good

Present the calendar table first. Wait for explicit "looks good" before opening
a single Canva API call.

---

## Gotcha: Template has more image slots than the brief provides photos for

**Why it matters:** Multi-image social templates (Instagram carousels,
product grids) can have 3+ image slots. When the brief gives you 1 photo
and the template demands 3, the unfilled slots silently render Canva's
stock landscape graphic — generic clouds and green hills where product
photos should be. The design looks "complete" until the owner opens it.

(Note: email rows skip Canva entirely in this skill — see SKILL.md Stage 3.
This gotcha applies only to social templates with multiple image slots.)

### ✗ Bad

Build manifest with one row per design ("Carousel — needs Hero_Image").
Upload the one photo. Generate. Carousel ships with slide 1 populated
and slides 2-3 both showing identical generic landscapes.

### ✓ Good

Build manifest slot-by-slot. Surface the gap explicitly:

```
The "3-product carousel" template has 3 image slots. The brief gave me
1 photo. How should I fill the other 2?

1. Reuse the same photo across all 3 slots
2. I'll send you 2 more photos
3. Pick a single-image template
```

Wait for the owner's choice before generating. Don't let placeholder
graphics ship.

---

## Gotcha: Trusting `status: success` without exporting and visually verifying

**Why it matters:** A successful autofill job means Canva accepted the
request and produced a design — not that the design contains the right
images. If an `asset_id` was empty, stale, or wrong-typed, the job still
returns `status: success` and the design renders with default placeholder
graphics. The only way to know is to look at the rendered output.

### ✗ Bad

```
Job status: success ✓
result.design.id: present ✓
→ Present to owner
```

Result: owner opens the carousel and sees stock landscape graphics in 3 of
4 designs.

### ✓ Good

After the job succeeds, export each design to a permanent PNG via
`POST /exports` (or `export-design` MCP). Look at each PNG and confirm it
contains real assets — not Canva's default landscape, not gray rectangles,
not lorem-ipsum text. Only present to the owner after visual verification
passes.

---

## Gotcha: One design in a batch fails to render

**Why it matters:** When 1 of 4 designs in a batch fails (job error, expired
preview URL, placeholder rendered) and you present the partial carousel
anyway, the owner sees three real designs and one "Show Image" gray
rectangle. They lose trust in the rest of the carousel even though it's
fine.

### ✗ Bad

```
Week 1 designs are ready:
[Option A — real preview]
[Option B — real preview]
[Option C — real preview]
[Option D — Show Image placeholder]
Which one should I use?
```

### ✓ Good

When you detect the broken design at Step 6 verification, regenerate just
that one design with the correct asset_id. Re-export, re-verify. Only
present once all four designs in the batch have permanent, verified
previews. If the second attempt also fails, ask the owner whether to skip,
swap template, or try a different photo.

---

## Gotcha: Generating assets without confirming all autofill fields have values

**Why it matters:** Canva autofill silently renders empty placeholders when a
field value is missing or the referenced `asset_id` doesn't exist. The result
is a professional-looking template with blank white rectangles where the
product photo and headline should be.

### ✗ Bad

Build calendar → immediately fire all `POST /autofills` in parallel → half
the designs come back with empty image placeholders because product photos
weren't uploaded first.

### ✓ Good

Build calendar → inventory every autofill field slot-by-slot → upload missing
product images → confirm all field values with owner → then generate designs
in parallel, with every field pre-populated.

---

## Gotcha: Passing invalid values to image autofill fields

**Why it matters:** When an autofill image field receives an empty string, a
file path, a URL, or a stale/invalid `asset_id`, Canva does not error — it
silently renders the template's default placeholder graphic (e.g., a generic
landscape with clouds and hills). The design looks "finished" but the hero
image is stock art, not the owner's product photo.

### ✗ Bad

Upload product photo → don't wait for the upload job to complete → pass the
`job_id` (not the `asset.id`) into the autofill data → design renders with
a placeholder landscape instead of the product photo.

### ✓ Good

Upload product photo via `POST /v1/asset-uploads` → poll
`GET /v1/asset-uploads/{job_id}` until `status == "success"` → extract
`asset.id` from the response → pass that exact ID into the autofill image
field. Verify every image field has a confirmed `asset.id` before calling
`POST /autofills`.

---

## Gotcha: Embedding Canva CDN thumbnail URLs in markdown

**Why it matters:** Canva's autofill response returns short-lived,
authenticated CDN URLs from `design.canva.ai`. These expire within minutes.
If Claude embeds them as markdown images (`![](design.canva.ai/...)`), they
render as broken "Show Image" placeholders by the time the message is shown.

### ✗ Bad

Generate 8 designs → manually embed each CDN thumbnail URL in the response
as `![Hero 1](https://design.canva.ai/xxx)` → all images show as broken
gray placeholders because the URLs expired before render.

### ✓ Good

Either let the native Cowork carousel render the tool result automatically,
or export each design via `POST /exports` and embed the **permanent** export
URL. As a final fallback, link to the design's permanent edit URL
(`https://www.canva.com/d/{design_id}`). Never re-embed `design.canva.ai`
URLs.

---

## Gotcha: Listing designs one-by-one as individual image blocks

**Why it matters:** When Claude lists each design as a separate block
("Hero 1 / [image] / Hero 2 / [image]"), the images render as broken
gray "Show Image" placeholders. Presenting all designs together in a
single grouped batch triggers Cowork's side-by-side carousel, which
renders correctly.

### ✗ Bad

```
Hero 1 — Multi-property portfolio
[Show Image]
View in Canva: https://canva.com/d/xxx

Hero 2 — Coastal market case study
[Show Image]
View in Canva: https://canva.com/d/yyy
```

### ✓ Good

Present all designs in one grouped response so they render as a
side-by-side carousel. Below the carousel, add a single prompt:

```
Here are 4 hero designs for Week 1. Scroll through the carousel
above and let me know which one to keep.
```

---

## Gotcha: Generating designs sequentially instead of in parallel

**Why it matters:** Generating designs one at a time means the owner waits
through N round trips instead of one. Fire all generation requests within a
batch at once and present selection after all jobs complete.

### ✗ Bad

Generate design 1 → wait → show it → generate design 2 → wait → show it →
… × 8 designs. Owner watches a slow drip for 10 minutes.

### ✓ Good

Fire all designs in the current batch at once → poll all jobs concurrently →
once all complete, export each → verify visually → then present.

---

## Gotcha: Auto-selecting a brand template for Pro/Teams users

**Why it matters:** Pro/Teams users have no brand-template API access. If
Claude guesses a template by name and generates with the wrong one, the owner
gets designs in the wrong colors/fonts and has to redo the work in Canva
manually.

### ✗ Bad

```
Found template "Square Post - Blue". Using this for all feed posts.
```
…followed by 8 designs in blue when the brand is green.

### ✓ Good

```
I found 3 templates in your Canva library that could work for feed posts:
1. Square Post - Blue  (last edited March 2026)
2. Summer Promo - Green  (last edited April 2026)
3. Product Feature Card  (last edited Jan 2026)

Which one should I use?
```

---

## Gotcha: Caption voice drift across a long calendar

**Why it matters:** When drafting 12–20 captions in one pass, the tone tends
to drift — early captions follow the brief's voice markers, later ones slip
into generic marketing copy. Owners notice immediately.

### ✗ Bad

Post 1: "Our handmade candles are the perfect summer gift 🌿" (matches brief: "warm, conversational")  
Post 10: "Elevate your ambiance with our artisanal fragrance collection." (corporate drift)

### ✓ Good

Before drafting, anchor on 2–3 voice markers from the brief (e.g., "casual,
friendly, uses light humor"). Re-read the first draft caption before writing
each new one. If the owner flags a voice mismatch on any caption, re-read that
caption and flag it as the recalibration point for the remaining drafts.

---

## Gotcha: Staging HubSpot posts without verifying `scheduledAt` is in the future

**Why it matters:** HubSpot rejects posts with `scheduledAt` in the past with
a validation error. If the calendar was built on an earlier date and the
owner is only now staging, some dates may have passed.

### ✗ Bad

Build calendar on April 1st for June posts → owner approves May 15th → try to
stage without checking → post for "April 30th 10:00 AM" returns 400.

### ✓ Good

Before calling `POST /social/posts`, compare each `scheduledAt` against the
current UTC time. If any post date has passed, surface it: "The post scheduled
for April 30th has already passed. Should I skip it, or reschedule it to next
week?"
