---
name: cash-flow-snapshot
description: >
  Reads AR/AP, historical cash timing, and known fixed costs from the ledger
  (MYOB, NetSuite, QuickBooks, Xero, or Zoho Books) or from PayPal, Square, or Stripe — or
  a CSV upload — and produces a 30/60/90-day cash flow forecast with
  percentage-variance confidence bands and named risk flags. Delivers a chat
  summary and a downloadable XLSX. Use when the user asks "forecast my cash
  flow," "will I make payroll," mentions "runway," or says "cash crunch."
  Falls back to CSV upload when no connector is live.
compatibility: "Requires one or more of: a ledger MCP (MYOB, NetSuite, QuickBooks, Xero, Zoho Books), PayPal MCP, Shopify MCP, Square MCP, Stripe MCP, file upload (CSV fallback). Output uses xlsx skill."
---

# Cash Flow Snapshot

Produces a 30/60/90-day cash flow forecast with percentage-variance confidence
bands and named risk flags. Delivers a two-part output: a concise chat summary
and a downloadable XLSX workbook.

**Quick start**

> "Will I make payroll next month?"

Claude pulls the current bank balance, AR/AP, and fixed costs from connected
sources, calculates expected inflows and outflows across 30, 60, and 90-day
windows, applies confidence bands from each customer's payment variance, and
flags specific risks by name.

---

## Workflow

### Step 1 — Identify available data sources

Check which connectors are live. Pull from every one that is, in one batch:

1. The ledger — MYOB, NetSuite, QuickBooks, Xero, or Zoho Books, whichever is connected — for AR aging, AP, fixed costs, and the cash balance. Ledgers are peers (`../../shared/connector-neutrality.md`); if two are connected, ask which is the source of record and take totals from that one only
2. PayPal — transaction history and settlement timing
3. Square — sales and payout history
4. Stripe — charge and payout history
5. Shopify — orders (`list-orders`) as the inflow, plus payout timing. Shopify on its own is enough to run: for a commerce business it is often the largest inflow. The payout read may fail because the connector's scopes exclude Shopify Payments — then ask the owner for their payout schedule and model from that; never infer a lag (`reference/v2_sources.md`)
6. CSV upload — when no connector is connected

If no connector is live and no file is attached, ask the user to either connect
a source or upload a CSV (income/expense tabular data, any reasonable format).
Note which sources were used in the output — this affects confidence band width.

**Always establish the starting cash balance** — "will I make payroll" is a
question about the balance, not the net. Pull it in Step 2, or ask: "What's in
the business account right now, and as of what date?" **Never assume one.** If
nobody knows, head the output "no opening balance — net change only" and drop
cash-on-hand from the risk flags.

### Step 2 — Pull the data

**From the ledger:**
- Balance sheet: bank and cash balances with the as-of date — the opening balance
  (MYOB holds none; see `reference/v2_sources.md`)
- AR aging report: customer name, invoice amount, invoice date, due date, days outstanding
- AP: vendor name, amount due, due date
- Recurring fixed costs: rent, payroll, subscriptions (look for recurring transactions)

**From Gusto, when connected:**
- The next payroll run's date and expected amount, and the regular pay-schedule
  cadence — the real numbers for the biggest fixed cost, instead of inferring
  payroll from recurring transactions. When Gusto and the ledger disagree on
  payroll, trust Gusto for timing and amount and say so in the output

**From PayPal / Stripe / Square:**
- Settlement history: transaction date, amount, settlement date
- Use settlement lag (transaction date → payout date) to compute each source's
  average and variance payment delay

**From CSV upload:**
- Parse as income/expense tabular data
- Required columns (flexible naming): date, amount, type (income or expense), description
- If columns are ambiguous, show the header row and ask the user to confirm mapping

### Step 3 — Compute historical payment timing

For each AR customer (or income source from CSV), calculate:
- **Mean payment lag** — average days from invoice/transaction date to receipt
- **Payment variance** — standard deviation of payment lag across last 6–12 payments
- Use variance to set confidence band width (see Step 4)

If fewer than 3 payments exist for a customer, use the population mean as the
point estimate and apply a ±30% variance band as the default. When running on
CSV data with sufficient history (≥3 payments per source), compute the band
from the actual payment variance — do not assume ±30%.

### Step 4 — Build the 30/60/90-day forecast

Produce three time windows: 0–30 days, 31–60 days, 61–90 days.

For each window, compute:

| Line | Method |
|---|---|
| Expected inflows | AR due in window, adjusted for mean payment lag |
| Expected outflows | AP due in window + fixed costs falling in window |
| Net cash position | Inflows − Outflows |
| Confidence band | ± weighted average payment variance as a % of expected inflows |

Confidence band formula:
```
band_pct = weighted_avg_stddev_days / avg_payment_lag_days
low  = net_cash × (1 − band_pct)
high = net_cash × (1 + band_pct)
```

Round band_pct to one decimal place. Cap at ±50% — higher variance means the
data is too thin to model; flag it instead (see Step 5).

### Step 5 — Flag named risks

Scan for conditions that push the low-band estimate negative or create a
liquidity crunch. For each risk found, produce a one-line flag:

- **Late-payer risk:** "Customer X historically pays 18 days late; that shifts
  their USD 8,400 invoice out of the 30-day window into day 48."
- **Payroll crunch:** "Payroll (USD 22,000) hits April 15. Opening balance USD 31,000
  on April 1, plus inflows, minus outflows, puts low-band cash on hand April 14
  at USD 19,200. Shortfall risk: USD 2,800." Needs a sourced balance.
- **Thin data warning:** "Only 2 payments on record for Customer Y — confidence
  band set to default ±30%."
- **No-connector warning:** "Running on CSV data only — no real-time AP or
  recurring cost data. Confidence bands are wider than normal."

Limit to the top 5 risks by severity (largest dollar impact first).

### Step 6 — Deliver outputs

**Chat summary** (always). Use a markdown table for the forecast, not a fenced
code block — the chat surface renders markdown tables; a fenced block shows up
as raw monospace text. Shape:

- Title line: Cash Flow Snapshot — <date range>
- Source(s): <connectors used>
- Opening balance: AUD X,XXX as of <date> (or: none on file — net change only)

Then the forecast as a markdown table, amounts carrying the business's currency
code (`../../shared/currency-and-locale.md`), never a bare symbol:

| Window | Expected | Low | High |
|---|---|---|---|
| 30-day net | AUD X,XXX | AUD X,XXX | AUD X,XXX |
| 60-day net | AUD X,XXX | AUD X,XXX | AUD X,XXX |
| 90-day net | AUD X,XXX | AUD X,XXX | AUD X,XXX |

Then risks as a short bulleted list under "⚠ Risks flagged: <count>".

**XLSX workbook** (always): read `xlsx/SKILL.md` first, then produce three sheets:

1. **Summary** — the 30/60/90 forecast table with confidence bands. Beneath
   each window row, expand inline sub-rows showing the individual transactions
   that make up its inflows (green) and outflows (red). This makes the estimates
   auditable without leaving the Summary sheet.

2. **Detail** — all transactions grouped by window, sorted by date within each
   group. Include a running net column (cumulative inflows minus outflows within
   the window) and a subtotal row at the bottom of each window showing total
   inflows, total outflows, and net. Grey out past transactions in a separate
   section at the bottom for reference. Ensure all three windows have rows even
   if one is empty — show a "No transactions in this window" placeholder row.

3. **Risks** — the flagged risks with dollar impact and affected window.

Save as `cash-flow-snapshot-[YYYY-MM-DD].xlsx`.

**The forecast page** (always, alongside the chat summary — never instead of
it), delivered per the owner's stored output preference — never default to a
markdown file. Check the `## Business context` block's `Output preference`
(shared style guide rule, `../../shared/artifact-style.md`):

- **Visual artifact (the default):** render the full forecast as an HTML page
  in the house style. The 30/60/90-day nets are stat tiles with the confidence
  range as each tile's context line; the transaction detail is a table with
  right-aligned tabular-nums amounts; each risk flag carries a status pill —
  critical for a projected shortfall, warn for late-payer and thin-data flags;
  sources and opening balance sit in a small header panel.
- **docx / md / notion / canva preference:** deliver the same content in that
  form — a DOCX or markdown file, a Notion page created via the connector
  (named destination, never overwriting), or a Canva Doc created via the Canva
  connector (a new design each run, named with the date; tables become
  lists); fall back to the visual artifact if Notion or Canva is not
  connected — and say that is why. The XLSX still ships alongside.
- **Best for skill:** use the visual artifact — a forecast is read at a glance
  and re-run often.

---

## After the run

One line on what just happened: the forecast is built and the risks are named.
Then offer the single most relevant next step, plus at most two others nearby:

- If a payroll crunch was flagged: "can I make payroll" runs `/plan-payroll`.
- "Who owes me money?" runs `invoice-chase` to pull collections forward.
- "Close the month" runs `/close-month` so next forecast runs on clean books.

Max three offers, and never repeat an offer the owner declined this session.

## Approval gates

This skill is read-only — no approval gate before generating the forecast.

Remind the user after delivery:
> "This forecast is based on [sources listed]. It is not a substitute for
> accounting advice — verify with your bookkeeper before making financing decisions."

---

## More sources, and a schedule

Read `reference/v2_sources.md` for the full mapping:

- **Shopify** — payments inflow timing, which is often the largest single inflow for a commerce business and settles on a delay worth modeling
- **NetSuite** — a ledger of record, common at the larger end of the segment: AR, AP, fixed costs, and the cash balance via reports and SuiteQL
- **Xero** — a ledger of record: aged receivables, bills, bank balances, and the organisation's currency and financial year
- **Ramp** — card spend that hasn't hit the books yet, which is the most common reason a forecast is quietly optimistic
- **Ramp balances** — real business and treasury account balances with history. When the owner banks with Ramp this is a sourced opening balance rather than a number they had to remember
- **MYOB** — AR and AP legs for MYOB shops. Read-only, and it holds **no bank or cash balances at all** — never source an opening balance from it

Nothing about the forecast logic changes. These are additional legs into the same model.

### Running on a schedule

This skill is schedulable. The monthly preset is a cash heads-up before the month turns.

Offer it once, after a forecast the owner found useful:

```
Want this monthly, a few days before month end? That's when it's most useful,
and it's the same forecast you just got.
```

Scheduling is a property of this skill. There is no separate command for it.

**QuickBooks summary fields lie.** Read `../../shared/quickbooks-report-traps.md` before quoting any total from a QuickBooks summary object: the AP aging summary nets vendor credits into its buckets and can show a negative overdue figure, and the P&L summary can report expenses as zero against real rows. Total the rows, or use the detail call.

## Reference files

| File | Load when |
|---|---|
| `reference/gotchas.md` | When a connector returns unexpected data or variance is extreme |
| `reference/examples/worked-example.md` | When modeling the output format for a new data shape |

## Using a tool that isn't listed

The connectors named in this skill are the tested paths, not a wall. If the owner wants this flow to use a tool that isn't connected or listed, offer `build-connector` — it checks the connector directory first and connects through Zapier otherwise, never hand-building against a raw API. Once the connection exists, the tool joins this skill like any other optional connector, under the same approval gates.
