---
name: close-month
description: Closes the books and turns them into a decision as a three-link chain — month-end-prep reconciles the ledger against every connected payment processor and writes the P&L narrative, cash-flow-snapshot then refreshes the 30/60/90-day forecast off the newly closed numbers rather than raw ones, and report-builder publishes and distributes the close packet. Requires a ledger (MYOB, NetSuite, QuickBooks, Xero, or Zoho Books) and uses Gusto, PayPal, Ramp, Shopify, Square, and Stripe when connected, falling back to statement or CSV uploads. Trigger on "close the month," "month-end," "close the books," "reconcile," "send the close packet to my accountant," or when the owner asks why revenue or margin moved last month. An owner who wants only the reconciliation and its flags, with no forecast refresh and no packet distribution, routes to month-end-prep directly.
---

Run the month-end chain. Close, then forecast off the closed books, then publish. The ordering is the product.

Parse arguments:
- `--month` (default: previous calendar month) — `YYYY-MM`
- `--save-to` (default `files`) — `files` (Drive / OneDrive), `desktop`, or `both`

**A ledger is required** — MYOB, NetSuite, QuickBooks, Xero, or Zoho Books, whichever is connected; they are peers (`../../shared/connector-neutrality.md`). If none is reachable, stop and say so. Reconciliation without a ledger is not a close. Offer the CSV path from `month-end-prep` rather than producing a partial packet. If two ledgers are connected, ask which holds the books being closed and name it in the packet.

## Step 1 — Close and reconcile (month-end-prep)

Run `month-end-prep` for the target month, start to finish.

- **In:** the target month.
- **Out:** the reconciliation table, the flagged items (uncategorized, suspicious duplicates, missing receipts), the P&L narrative, and the close packet XLSX plus one-page PDF.
- **Gate:** `month-end-prep`'s own Step 6 sign-off holds. The owner triages every flagged item — or explicitly skips it — before anything downstream runs.

**This step owns the numbers.** Nothing later in the chain recategorizes a transaction or restates revenue.

### The hard gate before Step 2

Do not start the forecast until the owner has signed off on the close. Say plainly what is waiting:

> "Books are closed for April — USD 3,200 in variances resolved, two receipts still missing. Ready to refresh your cash forecast off these closed numbers?"

If flagged items are still open, name them and ask whether to forecast anyway. A forecast built on eleven uncategorized transactions is a forecast built on a guess, and the owner deserves to know which they are getting.

## Step 2 — Forecast off the closed books (cash-flow-snapshot)

Run `cash-flow-snapshot` using the reconciled month as its historical base.

- **In:** the closed-month figures from Step 1 — actual AR collection timing, actual fixed costs as coded, actual settlement lag.
- **Out:** the 30/60/90-day forecast with confidence bands and named risks.
- **Gate:** none. The forecast is read-only.

**Say why this ordering matters, in the output.** A forecast run on raw books inherits every miscoded expense and every unmatched settlement. Running it after the close means the payment-timing history is real and the fixed-cost floor is right. One line is enough:

> "This forecast is built on April's closed books, so the collection timing and cost floor reflect reconciled numbers — not the raw register."

If the close surfaced something that moves the forecast — a duplicate vendor charge removed, a settlement finally matched — call out the delta against last month's forecast.

## Step 3 — Publish and distribute (report-builder)

Run `report-builder` to package and deliver the close.

- **In:** the P&L narrative and packet from Step 1, the forecast from Step 2.
- **Out:** the merged close packet — chat summary first, then the workbook. Save the definition so next month's close publishes the same pack without being described again.
- **Gate:** saving to the owner's own drive is automatic. **Sending to an accountant or anyone else is not** — draft the message, show it, and wait.

Merge, do not staple. The packet reads: what the month was, what the books say, what the next 90 days look like off those books, and what is still open.

Example, Okonkwo Mechanical: "April closed at USD 84,200, up 6% on March. Margin held at 38%. Two receipts outstanding. The 30-day forecast is USD 11,400 net at the midpoint — Rosewood's USD 12,400 is the swing."

## What not to do

- **Do not forecast before the close is signed off.** The ordering is the entire reason this is a chain.
- **Do not auto-fix a flagged item.** Show the gap, recommend the action, wait.
- **Do not delete a suspected duplicate without explicit confirmation.** Show both records side by side.
- **Do not restate a number downstream.** Step 1 owns the books; later steps cite them.
- **Do not send the packet to an accountant without approval.**
- **Do not proceed without a ledger.** Say what is missing, by category, and offer the CSV path.

## Output

End with a one-paragraph recap: revenue and margin, gaps still open, the 30-day forecast midpoint and its top risk, and the file paths. If anything was skipped rather than resolved, list it so the owner can come back to it.

Also render the merged close as one HTML artifact using the house artifact style (`../../shared/artifact-style.md`) — additive to the chat recap and the packet files, never instead of them. Revenue, margin percent, and the 30-day forecast midpoint are stat tiles with their comparison as context lines; the reconciliation and flagged items are a table with tabular-nums amounts and a status pill per row (good reconciled, warn skipped, critical unresolved); the 30/60/90 forecast gets its own panel; the open-items checklist closes the page.

## After the run

One line: the month is closed, forecast refreshed, packet published. Then the single most relevant next step, with at most two others nearby:

- If the forecast flagged a payroll risk: "can I make payroll" runs `/plan-payroll`.
- "Who owes me money?" runs `invoice-chase` on the AR the close just confirmed.
- "The weekly pack, on schedule" runs `/report-pack` so these numbers recur.

Max three offers. Never repeat an offer the owner declined this session.

## Using a tool that isn't listed

The connectors named in this skill are the tested paths, not a wall. If the owner wants this flow to use a tool that isn't connected or listed, offer `build-connector` — it checks the connector directory first and connects through Zapier otherwise, never hand-building against a raw API. Once the connection exists, the tool joins this skill like any other optional connector, under the same approval gates.
