---
name: content-strategy
description: >
  Analyzes sales data from PayPal and QuickBooks to find top performers and
  slow movers, layers in seasonality, and produces a prioritized 30-day
  content brief: what to push, what offers to run, what to hold. Strategic
  output only — no calendars or assets. Use when the user asks what to post,
  wants a content plan, asks what's selling, or what to promote this month.
---

# Content Strategy

## Quick start

When an SMB owner asks "what should I post this month?" or "what's my content plan?", this skill:

1. **Pulls sales data** from QuickBooks or PayPal (transaction history, product/service revenue by date)
2. **Identifies patterns** — top-selling products, slow movers, seasonal trends
3. **Layers in context** — seasonality (user-provided or industry benchmarks), past performance
4. **Produces a 30-day brief** — ranked recommendations of what to push, what to hold, what offers to consider
5. **Gets owner approval** before the brief feeds into `social-content-engine` for asset generation

The output is strategic only — no calendar scheduling, no creative assets.

---

## Workflow

### Step 1: Pre-flight check (QuickBooks only)

If using QuickBooks, verify the business profile is set up:

1. Call `company-info` to check if `Industry` is populated
2. If missing or "Unknown":
   - Ask: "I need your business category to pull the right seasonality benchmarks. What industry are you in?" (e.g., retail, services, SaaS)
   - Call `quickbooks-profile-info-update` with the user's industry
   - Confirm: "Profile updated. Ready to pull your sales data."
3. If profile is set, proceed to Step 2

**Note:** PayPal and Square do not require profile setup.

### Step 2: Clarify priorities & metrics

When triggered, ask the user:

- **"How do you want me to measure 'top performers'?"**
  - By total revenue?
  - By profit margin?
  - By sales velocity (how fast they're selling)?
  - Combination of the above?

- **"Do you have seasonality patterns in mind?"**
  - If yes: "Tell me about them" (capture user's known seasonality)
  - If no: "I'll use industry benchmarks for your category"

### Step 3: Pull and analyze sales data

Fetch data from the authenticated connector (QuickBooks, PayPal, or Square, user's choice):

- **Date range:** Last 90 days (or full history if <90 days available)
- **Extract:** Product/service name, date sold, revenue, quantity

**Connector-specific notes:**

- **QuickBooks:** Fetch invoice line items via `profit_loss_quickbooks_account` (pre-flight sets industry context). Read the rows or `monthlyBreakdown`; the response's `totalExpenses` reports 0 against real rows, so never read the summary fields
- **PayPal:** Fetch merchant transactions via `list_transactions`. *Rate-limiting:* If you hit rate limits, pause 30 seconds and retry once. If still blocked, gracefully offer: "PayPal is rate-limited. Would you like to switch to QuickBooks or Square instead, or I can continue with historical data I already pulled?"
- **Square:** Requires location ID first. Call `make_api_request(service="locations", method="list")` to discover available locations, then fetch orders for each location.

**No connectors at all?** This still runs, and it is a supported path — not a degraded one. Ask the owner to export their sales history and upload it. Name the export by the label they will actually see in the app:

- **QuickBooks** — Reports, then the "Sales by Product/Service Detail" report, set to the last 90 days, exported to Excel or CSV
- **PayPal** — Activity, then Download, set to the last 90 days, "Completed transactions" as CSV
- **Square** — Reports, then Item Sales, set to the last 90 days, exported as CSV

Any one of those carries product name, date, revenue, and usually quantity, which is everything Step 3 needs. A pasted list of what sold and roughly when also works — say plainly that the read is rougher, and run it.

**Fallback:** If <3 months of data, use industry seasonality benchmarks for the SMB's category (e.g., retail, services, e-commerce)

Identify:
- **Top 3–5 performers** (by user's chosen metric)
- **Bottom 3–5 slow movers** (consider holding or repositioning)
- **Trending up** (gaining momentum in last 30 days)
- **Trending down** (losing momentum)

### Step 4: Layer in seasonality

- **User-provided:** If they shared seasonal patterns, weight recommendations against them
- **Industry benchmarks:** For categories without strong user data (e.g., "Q1 is strong for tax services")
- **Timing:** Flag products that should ramp up/down in the next 30 days based on seasonal patterns

### Step 5: Build the 30-day brief

Structure:
- **Executive summary** (1–2 sentences: "Your best sellers are X and Y. Seasonal shift to Z is starting.")
- **Push hard** (Top 2–3 products + recommended content angle, e.g., "Case study on ROI", "How-to video")
- **Hold steady** (Middle performers; maintain visibility but no heavy lift)
- **Reposition or pause** (Slow movers; consider discounting, bundling, or pausing)
- **Seasonal opportunities** (What's coming next month that you should position for now)
- **Recommended offers** (Bundle, discount, or free-trial strategy based on data)

Example length: **200–400 words** (brief and actionable, not essay-length).

### Step 6: Owner approval & iteration

Present the brief to the owner. Ask:
- "Does this match your gut?"
- "Anything to adjust?"
- "Ready to feed this to social-content-engine for asset generation?"

Iterate if needed; once approved, return the final brief as structured JSON (ready for downstream tools).

---

## More sources, and direct invocation

Read `reference/v2_sources.md` for the mapping:

- **Shopify** — per-SKU velocity, variant performance, and product images that flow straight into asset generation downstream
- **Stripe** — subscription and recurring revenue, where relevant

### Direct invocation

If the owner asks for a sales brief, run this and return the brief. Don't route them anywhere.

## Gotchas & edge cases

See [`reference/gotchas.md`](reference/gotchas.md) for common pitfalls.

---

## Examples

See [`reference/examples/`](reference/examples/) for worked examples (SaaS, retail, services).

---

## Output

**Deliver the 30-day brief per the owner's stored output preference — never default to a markdown file.** Check the `## Business context` block's `Output preference` (shared style guide rule, `../../shared/artifact-style.md`):

- **Visual artifact (the default):** render the brief as an HTML page in the house style — what to promote as the lead, the why behind each pick with its numbers in tabular-nums, and the channel call per push. The structured JSON for downstream tools rides along unchanged; it is an input to other skills, not a second deliverable.
- **docx / md / notion / canva preference:** deliver the same content in that form — a DOCX or markdown file, a Notion page created via the connector (named destination, never overwriting), or a Canva Doc created via the Canva connector (a new design each run, named with the date; tables become lists); fall back to the visual artifact if Notion or Canva is not connected — and say that is why.
- **Best for skill:** use the visual artifact — this output is a decision page, not prose.

## After the brief

The 30-day brief is approved and ready to act on. The natural next step is "make the content" — `social-content-engine` turns the brief into the standing calendar and the posts. Also nearby: "run this brief" (`canva-creator`) for a one-shot campaign build from this exact brief, and "is my marketing working" (`growth-pulse`) to check whether last month's push paid off. Offer at most three, and skip any offer the owner already declined this session.

## Using a tool that isn't listed

The connectors named in this skill are the tested paths, not a wall. If the owner wants this flow to use a tool that isn't connected or listed, offer `build-connector` — it checks the connector directory first and connects through Zapier otherwise, never hand-building against a raw API. Once the connection exists, the tool joins this skill like any other optional connector, under the same approval gates.
