# Example: Retail boutique — 18 months of data

**Business:** Vintage clothing boutique
**Trigger:** "What should I push this month?"
**Data source:** QuickBooks (18 months)
**User's metric:** Revenue
**User's seasonality:** "We peak April–May and November–December. Dead in July–August."

---

## Input data summary

- Total revenue (18 months): USD 67,500
- Top product category: Vintage leather jackets (USD 18,200 / 27% of revenue)
- Second: 90s band tees (USD 12,400 / 18%)
- Third: High-waisted denim (USD 9,800 / 14%)
- Slowest: Vintage hats (USD 2,100 / 3%)

**Trending up:** Band tees (growing 12% month-over-month for 3 months)
**Trending down:** Vintage accessories (declining 8% month-over-month)

---

## The brief (ready for owner approval)

### Executive Summary

Your bestseller is vintage leather jackets — they consistently drive 27% of revenue. Band tees are surging and should be featured. April peak season is starting; push jackets and tees hard. July slowdown is coming; plan summer clearance strategy for slower items.

### Push hard (next 30 days)

1. **Vintage leather jackets**
   - What to say: "Built to last. Investment pieces with character." (customer testimonials about durability)
   - Recommended angle: Behind-the-scenes sourcing story, care/styling tips
   - Timeline: Start mid-April for May peak

2. **90s band tees**
   - What to say: "Nostalgia + authenticity. No reproductions, all vintage." (emphasize rarity)
   - Recommended angle: "Which era are you? 1990s vs 2000s collector's guide"
   - Timeline: Capitalize on momentum now; feature weekly

### Hold steady

- **High-waisted denim** — solid performer, 14% of revenue. Maintain weekly rotation in feed; don't over-index.

### Reposition / pause

- **Vintage hats** — only 3% of revenue. Options:
  - Bundle with leather jackets ("Complete the look")
  - Offer 20% off to test demand
  - Or pause until holiday season (Christmas styling posts)

- **Vintage accessories** — declining. Similar options: bundle or pause until Q4.

### Seasonal opportunity

- **July–August slowdown:** Plan clearance content for May/June. "Summer refresh" angle for lighter pieces. (Consider a flash sale in early July to drive traffic during slow season.)
- **November–December:** Position leather jackets as holiday gifts (luxury, timeless); feature gift guides in October.

### Recommended offers

1. **Bundle:** Jacket + tee + belt = styled outfit at 5–10% bundle discount
2. **Flash sale:** Mid-July, 15% off slower items to build July traffic
3. **Free perks:** First buyer gets free styling guide or cleaning cloth

---

## Next steps

- **Owner approval:** "Does this feel right? Anything to adjust?"
- **Feed to social-content-engine:** Once approved, pass this brief to `social-content-engine` to generate social posts, emails, and graphics for the next 30 days.
