---
name: grow-pipeline
description: Fills the funnel end to end without the owner babysitting it — reads the market and the competition for context, builds a ranked list of named prospects with a reason attached to each, writes personalized outreach in the owner's own voice, and logs every touch to the CRM. Chains lead-finder, outreach-composer, and crm-autopilot behind a web-native market read, with an owner approval at every handoff. Use this whenever the owner wants more pipeline rather than one specific piece of it, including phrasings like "I need more leads," "fill my funnel," "who should I be calling and what do I say," "find me customers like my best ones and reach out," "build me a prospect list and write the emails," or "sales has gone quiet, get something moving." Reach for it when the owner describes wanting new business generally rather than asking for a list or a single email.
---

Run the pipeline-building chain: a web-native market read for context, then `lead-finder` for the list, `outreach-composer` for the copy, and `crm-autopilot` for the record. Each skill keeps its own gates, and this command does not loosen any of them.

Connectors: Apollo (or Clay) plus HubSpot is the full path. Mail (Gmail or Microsoft 365) adds sending. Zoom adds recorded discovery and sales calls to Step 4's logging — read-only, only meetings the owner hosted or attended, and its recordings list covers a one-month window per call, so a sweep asks month by month rather than for a range it cannot return. With none of them, web research plus an uploaded customer CSV goes in, a ranked list and drafted outreach come out for the owner to send by hand, and the log lives in a spreadsheet. That is a real run.

## Step 1 — Market context first (web research)

Run this leg inline and keep it scoped to what informs targeting — not a full weekly brief. Scan public sources on the owner's competitors and their market: sites and pricing, ad and social activity, job postings, and press.

**In:** the competitor watchlist if one exists, plus public sources. Win-loss data from HubSpot when connected, which is the sharpest signal available and is not public.

**Out:** what changed in the market, which competitors show up in lost deals, and where demand is moving. Observed facts and inferences labeled separately, always.

**Gate:** show the owner the read and ask whether it changes who to target. One question. If nothing material changed, say so in three lines and move on — a quiet market is a valid answer and does not stall the chain.

## Step 2 — Build the list (lead-finder)

Trigger the `lead-finder` skill workflow, carrying Step 1's context in as targeting input.

**In:** the owner's real customer base from QuickBooks, HubSpot, or an uploaded CSV, plus the market read. The ideal customer profile is derived from who actually pays, never asked for in the abstract.

**Out:** 40 to 60 ranked companies with a named person, a reason to call, and a fit-signal-reachability score on each. Inferred contacts marked as inferred.

**Gate:** the owner gets one correction pass on the profile before the list is built — "yes, but not the ones under 10 employees" is worth more than any enrichment. Then they approve the list before any copy is written.

**Gate:** writing the list into HubSpot needs its own yes, with the count of contacts and companies stated. Declining is fine; the XLSX is the deliverable.

## Step 3 — Write the outreach (outreach-composer)

Trigger the `outreach-composer` skill workflow against the approved list.

**In:** the ranked prospects with their reasons, plus the shared voice profile. If no profile exists, it gets built from 15 to 30 of the owner's own sent messages before a word is written.

**Out:** a grounded sequence per prospect — first message under 120 words, every touch carrying a fresh reason to exist, run against the slop test before the owner sees it.

**Gate:** the owner reads message one in full and skims the shape of the rest, then edits. Expect edits. Every correction folds back into the voice profile so it does not have to be made twice.

**Gate:** sending needs an explicit yes for that specific batch, stating how many messages, to whom, on what schedule, from which account. Approval for message one is not approval for the follow-ups — confirm those separately or leave them as drafts.

**Gate:** prospects whose email address was inferred rather than verified are flagged and approved as their own group. Bounces at volume damage the owner's sending domain for months, and that damage reaches their real customer mail.

Without a mail connector the whole thing runs draft-only, formatted to paste anywhere.

## Step 4 — Log it (crm-autopilot)

Trigger the `crm-autopilot` skill workflow in log mode.

**In:** every touch that was sent or drafted, with who, when, and where it sits in the sequence.

**Out:** activity logged against the right contact and deal, a next step with a date on every open row, and the quiet ones surfaced for the next pass.

**Gate:** CRM writes are approved. Contact creation is announced before it happens. Deal stage and amount are proposed, never written. Nothing is ever deleted.

Without a CRM, the log goes to the lightweight spreadsheet so the next run knows who was already contacted. Contacting someone twice with the same opener is a visible, avoidable mistake.

## Approval gates (must hold)

- No outreach sends without an explicit batch approval — drafts until then.
- Inferred contacts are flagged and approved separately from verified ones.
- No CRM write without a yes, and no deal created unprompted.
- No fabricated email address, phone number, or competitor fact enters the chain at any step.
- If a connector fails — Apollo, HubSpot, the mail connector — name it, and ask whether to retry, fall back to files, or stop.

## What not to do

- **Do not skip the market step to get to the list faster.** It is what makes the reasons on each row specific instead of generic.
- **Do not pad the list.** Forty researched rows Ray Okonkwo will actually call beat five hundred scraped ones he bounces off.
- **Do not merge a company name into a template and call it personalized.** If the message could go to anyone with two words changed, it is not ready.
- **Do not treat one approval as approval for the chain.** The list, the copy, the send, and the CRM write are four separate decisions.
- **Do not send to inferred addresses in the same batch as verified ones.**
- **Do not treat missing Apollo as a blocker.** Web research plus a customer export is a designed path.

## Output

**Deliver the pipeline package per the owner's stored output preference — never default to a markdown file.** Check the `## Business context` block's `Output preference` (shared style guide rule, `../../shared/artifact-style.md`):

- **Visual artifact (the default):** render the run as an HTML page in the house style — prospects found, drafted, and sent as stat tiles, the list as rows with each row's reason, and an inferred-contact pill where one applies. **Each drafted message is a copy block** so the owner can copy it and send it by hand.
- **docx / md / notion / canva preference:** deliver the same content in that form — a DOCX or markdown file, a Notion page created via the connector (named destination, never overwriting), or a Canva Doc created via the Canva connector (a new design each run, named with the date; tables become lists); fall back to the visual artifact if Notion or Canva is not connected — and say that is why.
- **Best for skill:** use the visual artifact — this output is a list the owner works from, not prose.

End with a one-paragraph recap: what the market read said, how many prospects made the list and how it was built, how many messages were drafted versus sent and to whom, what was written to the CRM, and what still needs the owner.

Then one short close: the funnel is filled and every touch is logged. The natural next step is "leads are going cold" — `speed-to-lead` catches the replies and new inbound this outreach generates before they cool. Also nearby: "win back quiet customers" (`/reactivate`) for the customers already lost, and "is my marketing working" (`growth-pulse`) to see whether the pipeline push shows up in the numbers. Offer at most three, and skip any offer the owner already declined this session.

## Using a tool that isn't listed

The connectors named in this skill are the tested paths, not a wall. If the owner wants this flow to use a tool that isn't connected or listed, offer `build-connector` — it checks the connector directory first and connects through Zapier otherwise, never hand-building against a raw API. Once the connection exists, the tool joins this skill like any other optional connector, under the same approval gates.
