---
name: growth-pulse
description: >
  Answers one question for an SMB owner — is the growth engine actually working?
  Pulls sales trend by channel, funnel conversion, campaign return, best and
  worst performing products, and customer sentiment from whatever is connected,
  then ends with the three growth actions worth taking this week. The growth-side
  twin of business-pulse, which covers the finance side. Use this whenever the
  owner asks how marketing or sales is performing, whether a campaign paid off,
  where leads are coming from, why the pipeline is stalling, which products are
  moving, or says anything like "is my marketing working," "growth check,"
  "how's the funnel," or "where should I put my money next month." Reach for it
  even when the owner names a single channel rather than growth overall.
---

# Growth Pulse

One page that answers whether the growth engine is working, and what to do about it this week.

Owners describe pulling numbers from three dashboards and trying to find the story themselves. The story is the deliverable here — not the dashboards.

## Step 1 — Pull everything in parallel

Dispatch all connector calls in a single batch. See `reference/data_sources.md` for the metric-to-tool mapping. Serial pulls turn this into a wait nobody sits through twice.

- **HubSpot** — deals by stage, new contacts, lead source, win rate, cycle time, stalled deals
- **PayPal, Stripe, Square** — revenue trend, transaction counts, refunds
- **Shopify** — orders, SKU-level revenue, repeat purchase rate
- **QuickBooks** — realized revenue, the number the books agree with
- **TikTok Ads** — last week's spend, impressions, clicks, results, and cost per result per campaign, from the native connector (`report_integrated_get`, last 7 days against the prior 7), so paid spend sits beside the sales it claims to drive
- **Mailchimp** — campaign, e-commerce, and audience-growth analytics, with revenue attribution on campaigns
- **Gmail or Microsoft 365** — inbound inquiry volume and response times
- **Public reviews** — recent ratings and review text, via web research

If a source errors or is missing, record it and move on. This skill is designed to say something useful on one connector and something excellent on six.

**Zero connectors is a supported path.** Ask for exports — a CRM deal export, a sales report, an ads performance CSV — and build the same pulse from files. Say it plainly rather than stalling.

## Step 2 — Compute the five views

Read `reference/thresholds.md` for the cutoffs. Compute each view and assign it a status.

1. **Channel trend** — revenue by channel this period versus last, and versus the same period last year where available
2. **Funnel conversion** — leads in, qualified, opportunities, won; the conversion rate between each step and where the biggest drop-off sits
3. **Campaign return** — spend versus attributed revenue per campaign, and cost per lead
4. **Product performance** — top three and bottom three by revenue and by growth rate
5. **Customer sentiment** — recent review scores, review themes, disputes, churn signals

A view with no data gets marked "n/a" and named in the appendix. It does not silently vanish.

## Step 3 — Find the actual story

This is where the skill earns its keep. Five views on their own are still a dashboard. The job is to connect them.

The connections that matter most:

- **Spend rising while cost per lead rises** means the channel is saturating, not scaling
- **Strong lead volume with falling win rate** points at lead quality or response speed, not at marketing
- **One product carrying the whole trend** means the growth is more fragile than the total suggests
- **Sentiment dropping while revenue holds** is the early warning that shows up in revenue two months later
- **A stage where the funnel drops off sharply** is usually worth more than any new campaign

Look for the single sentence that explains the period. Lead with it.

## Step 4 — Write the three actions

Every pulse ends with exactly three actions. Not five, not a list of everything noticed.

Each action needs three things or it isn't an action:

- **What to do** — specific enough to start today
- **Why** — the number from this pulse that justifies it
- **What it's worth** — the rough size of the opportunity or the risk

Rank them by size of impact, not by ease. Owners can decide what's easy; only this pulse can tell them what's big.

If the honest answer is that nothing needs to change, say that. A pulse that manufactures three actions every week trains the owner to ignore them.

## Step 5 — Compose

Use the exact structure in `reference/output_template.md`. Include only sections with real data.

Writing rules:

- Numbers lead, words follow. Not "paid social performed well" — "paid social drove 41 leads at USD 18 each, down from USD 31 last month."
- Every number carries its comparison. A figure with no baseline is a missed insight.
- Name the specific campaign, product, channel, or customer. "Some campaigns underperformed" is unusable.
- No marketing vocabulary the owner doesn't use. Not "top of funnel velocity" — "how many new leads came in and how fast."
- If a section has nothing worth saying, write "No material change" and move on.

## Step 6 — Deliver the pulse page

Alongside the chat pulse — additive, never a replacement — deliver the full pulse per the owner's stored output preference — never default to a markdown file. Check the `## Business context` block's `Output preference` (shared style guide rule, `../../shared/artifact-style.md`):

- **Visual artifact (the default):** render the pulse as an HTML page in the house style. Each of the five views gets a panel; revenue trend, cost per lead, and win rate are stat tiles with their comparison as the context line; campaign return and product performance are tables with tabular-nums spend and revenue columns; each view's status becomes a status pill (good, warn, critical, or n/a in plain text); the three actions close the page in their own panel, ranked.
- **docx / md / notion / canva preference:** deliver the same content in that form — a DOCX or markdown file, a Notion page created via the connector (named destination, never overwriting), or a Canva Doc created via the Canva connector (a new design each run, named with the date; tables become lists); fall back to the visual artifact if Notion or Canva is not connected — and say that is why.
- **Best for skill:** use the visual artifact — five views compare best side by side on one screen.

## Step 7 — Offer to save, once

After presenting, offer once to save the pulse as a file or post it to Slack. Posting to Slack is an outward write, so it only happens on that explicit yes — the offer is the approval gate. If yes, do it. If no or no response, move on. Do not ask twice.

Then close with what the pulse found in one line, plus the single most relevant next step and at most two others nearby:

- If the actions point at content or promotion: "what should I promote" runs `content-strategy`.
- If the funnel is the problem: "fill my funnel" runs `/grow-pipeline`.
- For the finance-side twin: "how's the business doing" runs `business-pulse`.

Max three offers. Never repeat an offer the owner declined this session.

## Scope variants

Owners often want a slice rather than the whole pulse:

- **"How did the campaign do"** — campaign return only, plus the sentiment check
- **"How's the pipeline"** — funnel conversion and stalled deals only
- **"What's selling"** — product performance only
- **"Are we getting reviews"** — sentiment only
- **"Where should I spend next month"** — channel trend and campaign return, with the three actions weighted toward budget

Give them the slice they asked for. Don't force the full pulse on a narrow question.

## What not to do

- **Do not ask permission before pulling data.** The skill was invoked. Run it.
- **Do not invent attribution.** If a campaign's revenue can't be traced, say the attribution is unavailable rather than assigning revenue on a guess. Fake attribution has moved real budgets.
- **Do not report CRM forecast value as revenue.** Deal values are hopes; invoices are facts. Label which is which.
- **Do not double-count across sources.** A Shopify order settled in Stripe is one sale. Pick one revenue source and name it.
- **Do not double-count inside one source.** The sales-by-customer summary returns both a parent summary row and a separate total row for the same customer. Filter rows marked as totals before you rank customers or compute concentration, or the same customer lands in the list twice and the concentration figure comes out too high.
- **Do not manufacture urgency.** If growth is steady, the pulse should read as steady.
- **Do not read expenses or margin from the QuickBooks P&L summary.** Total the rows (`../../shared/quickbooks-report-traps.md`, Trap 2).

## Reference files

- `reference/data_sources.md` — connector to metric mapping, with fallbacks
- `reference/thresholds.md` — status cutoffs for each of the five views
- `reference/output_template.md` — exact output structure
- `reference/gotchas.md` — the failure modes that produce confidently wrong growth advice

## Using a tool that isn't listed

The connectors named in this skill are the tested paths, not a wall. If the owner wants this flow to use a tool that isn't connected or listed, offer `build-connector` — it checks the connector directory first and connects through Zapier otherwise, never hand-building against a raw API. Once the connection exists, the tool joins this skill like any other optional connector, under the same approval gates.
