# Thresholds

Status cutoffs for each view. These are SMB defaults — they should be tuned to the owner's actual targets.

Any threshold still marked "confirm with owner" should produce a one-line note at the top of the first pulse so the owner knows to correct it.

---

## Channel trend

**Revenue versus prior period**
- Green: flat or growing
- Yellow: down 0% to 10%
- Red: down more than 10%

**Revenue versus same period last year**
- Green: up 10% or more
- Yellow: down 5% to up 10%
- Red: down more than 5%

**Channel concentration**
- Green: no single channel above 60% of revenue
- Yellow: one channel at 60% to 80%
- Red: one channel above 80% — this is a fragility flag even when the trend is up

---

## Funnel conversion

**Lead volume versus prior period**
- Green: flat or growing
- Yellow: down 0% to 20%
- Red: down more than 20%

**Win rate**
- Green: 20% or higher — confirm with owner, this varies enormously by industry
- Yellow: 10% to 20%
- Red: below 10%

**Stage drop-off**
- Green: no single stage loses more than 50% of what enters it
- Yellow: one stage loses 50% to 70%
- Red: one stage loses more than 70% — this is almost always the highest-value finding in the pulse

**Response speed**
- Green: median first response under 1 hour
- Yellow: 1 to 24 hours
- Red: over 24 hours

Response speed deserves attention out of proportion to its size. Inbound leads go cold fast, and it is the cheapest thing on this list to fix.

---

## Campaign return

**Return on ad spend**
- Green: 3x or better
- Yellow: 1.5x to 3x
- Red: below 1.5x

**Cost per lead, trend**
- Green: flat or falling
- Yellow: rising 0% to 25%
- Red: rising more than 25%

A rising cost per lead alongside rising spend means the channel is saturating. More budget will not fix it, and recommending more budget there is the most common way this pulse gives bad advice.

---

## Product performance

**Top and bottom**
- Always name the top 3 and bottom 3 by revenue
- Flag any product whose revenue moved more than 25% either direction

**Concentration**
- Green: top product under 30% of revenue
- Yellow: 30% to 50%
- Red: above 50% — name it, because the whole trend is really that one product

---

## Customer sentiment

**Average review score, trailing 90 days**
- Green: 4.3 or higher
- Yellow: 3.8 to 4.3
- Red: below 3.8

**Review score trend**
- Green: flat or improving
- Yellow: down up to 0.3
- Red: down more than 0.3

**Disputes and chargebacks**
- Green: under 0.5% of transactions
- Yellow: 0.5% to 1%
- Red: above 1%

**Repeat purchase rate**
- Green: flat or improving
- Red: down more than 10% versus prior period

---

## A note on applying these

Thresholds set the status color. They do not write the finding.

"Win rate is yellow" is not useful. "Win rate fell to 14% from 22%, and the drop is entirely in leads from the trade show list" is. Use the cutoffs to decide what deserves attention, then go look at why.
