---
name: inventory-planner
description: >
  Works out what to reorder and when, from what is actually selling: pulls
  sales history and stock on hand from Shopify, Square, NetSuite, or an
  uploaded CSV, computes 7-day and 28-day sales velocity per item, projects a
  conservative stockout date for each, sizes a 60-day reorder quantity, and
  drafts the purchase orders and vendor emails to cover it. Flags the money
  sitting still too — overstock, dead stock, and zero-velocity items, reported
  as slow movers to clear rather than things to buy more of. Seasonality is
  applied where the history supports it and named where it does not. Nothing
  is ordered and no vendor is emailed without approval. Reach for this
  whenever stock comes up — "what do I need to reorder," "am I going to run
  out," "what should I order this month," "we keep running out of filters,"
  "how much cash is sitting in the warehouse," "what is not moving," or "draft
  a PO for my supplier."
---

# Inventory Planner

Buy what sells, before it runs out, and stop buying what doesn't.

Stock is cash the owner already spent. Two things go wrong: running out of the item customers came for, and sitting on a pallet of something nobody wants. Both are visible in the sales history well before they become a problem, which is what this skill reads for.

## Step 1 — Get sales and stock

**Preferred:** Shopify for sales and inventory levels. Square and NetSuite work the same way.

**Fallback, fully supported:** a CSV of sales history plus a stock-on-hand count. Two files, or one with both. This path works with zero connectors and gives the same output. Many businesses count on a clipboard, and that is a legitimate input.

You need, per item: SKU, name, units sold by date, current stock on hand, unit cost, unit price, vendor, and lead time if known. Missing lead time is asked for once and remembered — see `reference/data_sources.md`.

**Say what the count is as of.** A stock figure two weeks old produces a stockout date two weeks wrong.

## Step 2 — Compute velocity, both windows

For every item, compute:

- **7-day velocity** — units per day over the last week. Catches what is happening now.
- **28-day velocity** — units per day over four weeks. The stable baseline.

Both matter, and disagreement between them is information. An item selling three times its 28-day rate this week is either trending or had one bulk order, and those need different responses. `reference/velocity_and_reorder.md` covers how to tell them apart.

Exclude one-off distortions from the baseline where you can identify them: a single wholesale order, a returned batch, a stockout period where the item could not sell. **A period of zero sales because there was no stock is not zero demand**, and treating it as such is how an item gets under-ordered forever.

## Step 3 — Project stockout dates, conservatively

Stockout date is stock on hand divided by the daily velocity you trust least — the higher of the two windows. Being early is cheap; being late loses the sale.

Then compare against lead time. The number that matters is not when it runs out, it is whether there is still time to order:

- **Past the point of no return** — lead time exceeds days of cover. Already going to stock out. Say so plainly.
- **Order now** — cover is within lead time plus a safety buffer.
- **Order soon** — comfortable, but on the next cycle.
- **Fine** — no action.

**Never state a stockout date for an item with no reliable velocity.** New items with two weeks of history and items whose sales were interrupted get flagged as "not enough history," by name.

## Step 4 — Size the reorder

Default target is **60 days of cover plus the lead time**, sized on the **28-day rate** — not on the faster of the two. The stock has to last from the day it lands until the next order lands, so leaving the lead time out runs the item short by exactly that many days every cycle. Then adjust for pack size, minimum order quantity, and what is already on order.

The two rates do different jobs and both get named on the line: the higher one says when it runs out, the 28-day one says how much to buy. Sizing a 60-day order off a one-week spike is how cash ends up in a pallet.

Never size a reorder without subtracting inbound stock. Double-ordering a slow item is how a business ends up with three years of it.

Round to the vendor's pack size and say which direction you rounded. Show the dollar cost of every recommendation — the owner is deciding about cash, not units.

## Step 5 — Handle the items that are not moving

Zero-velocity and very slow items are a separate list with a separate purpose. **They are never reorder candidates.**

- **Zero velocity** — no units in 28 days. Report as a slow mover with the cash tied up in it. **Never compute days of cover for these** — nothing is selling, so nothing is running out, and the number is either an error or nonsense. The one exception is an item inside a season the owner has named, which goes on a dated watch list instead of the clear-out list.
- **Overstock** — more than 120 days of cover. Report the excess units and the dollars.
- **Dead stock** — no movement in 90 days. Suggest clearing, bundling, or discounting.

Total the cash sitting in these. That figure is usually the most surprising number in the whole report and often the most useful one.

## Step 6 — Apply seasonality only where history supports it

With at least a year of history, compare the coming period against the same period last year and adjust.

**With less than a year, say so and do not adjust.** A seasonal multiplier invented from nine months of data is a guess wearing a suit. Ask the owner instead — they know their season better than a short history does. `reference/seasonality.md` covers both paths.

## Step 7 — Present the buy list

Lead with the total dollar amount and the count of items about to stock out. Then: order now, order soon, slow movers, and anything with too little history to judge.

Every line carries the numbers behind it — velocity, days of cover, lead time, quantity, cost. An owner who can see the reasoning approves in a minute; one who cannot rebuilds the whole thing by hand.

Render the buy list as an HTML artifact using the house artifact style (`../../shared/artifact-style.md`): a stockout table sorted by stockout date with mono tabular-nums numerals, urgency status pills (order now / order soon / fine / past the point of no return), a reorder panel with quantities and dollar totals, and a slow-movers section with the cash tied up in it. The chat summary stays — the artifact is the full picture, not the only one.

## Step 8 — Draft POs and vendor emails, with approval

Purchase orders commit money and vendor emails go out under the owner's name, so both wait for an explicit yes.

State the vendor, the line items, and the total before asking. Draft the vendor email in the owner's voice per [the shared voice profile](../../shared/voice-profile.md). **If no profile exists yet, follow that file's "When there is no sample" instruction** — ask for three emails they have already sent a supplier. If they would rather not, write the email plain and neutral and say it is not in their voice. Never invent a personality for someone's vendor relationship.

With Google Calendar connected, offer a recurring block for the restock decision — this works far better as a rhythm than as a fire drill. Keep the approved PO document here — this skill owns it. With QuickBooks or NetSuite connected, hand `ap-processor` the coded memo for each one (vendor, PO number, total, expected date, and the account, class, and job), so the bill three-way-matches against a real record when it arrives. `ap-processor` reads POs; it does not create them.

## Closing offer

Close with one line on what was decided — the total buy and the items about to run out. Then offer the most relevant next step with its exact trigger phrase: "reorder" (`/restock`) when the owner wants the POs drafted and sent end to end. Up to two more from the router's table, such as "cash forecast" (`cash-flow-snapshot`) or "pay the bills" (`/pay-the-bills`). Three offers at most, and never repeat one the owner already declined this session.

## What not to do

- **Do not invent a velocity, a lead time, or a stockout date.** Too little history is reported by SKU, not smoothed over.
- **Do not treat an out-of-stock period as zero demand.** It is suppressed demand and it biases everything downstream.
- **Do not recommend reordering a zero-velocity item.** No sales means stop buying, not buy more.
- **Do not size a reorder without subtracting what is already inbound.**
- **Do not apply seasonality without a year of history.** Ask the owner instead.
- **Do not send a PO or a vendor email without approval.** Both spend money or spend goodwill.
- **Do not report units without dollars.** The owner thinks in cash.

## Reference files

- `reference/data_sources.md` — Shopify, Square, NetSuite, and the CSV path, with required fields
- `reference/velocity_and_reorder.md` — the 7/28-day math, distortion handling, and reorder sizing
- `reference/seasonality.md` — when to adjust, when to ask, and how to say which you did
- `reference/po_drafting.md` — purchase order structure and vendor email drafting
- `reference/gotchas.md` — the mistakes that stock out a bestseller or bury cash in a pallet

## Using a tool that isn't listed

The connectors named in this skill are the tested paths, not a wall. If the owner wants this flow to use a tool that isn't connected or listed, offer `build-connector` — it checks the connector directory first and connects through Zapier otherwise, never hand-building against a raw API. Once the connection exists, the tool joins this skill like any other optional connector, under the same approval gates.
