# Gentle Reminder — Good Customer Example

**Scenario:** Acme Corp, USD 1,200 invoice, 18 days past due. Paid on time in 5 of 5 prior invoices.

**Score:** `good-payer` · **Tone:** Gentle

---

**Subject:** Quick reminder: Invoice #1042 for USD 1,200

Hi Sarah,

Just a quick note — Invoice #1042 for USD 1,200 was due on April 9 and I haven't seen payment come through yet.

I know things get busy — if it's already on its way, please disregard! If not, here's the link to pay online: [Pay Invoice #1042 — USD 1,200]

Thanks so much, and let me know if anything looks off on the invoice.

[Owner name]

---

**Why this works:**
- Opens with assumption of oversight, not accusation
- Gives an easy out ("if it's already on its way")
- Single call to action — one payment link
- Short. No lecture, no policy statement.
