# Gotchas

Known failure modes for invoice-chase.

---

**Customer paid via check or bank transfer — not visible in PayPal.**

The PayPal cross-reference only catches PayPal payments. A customer who paid by check or ACH may still appear as overdue in AR. Note this in the summary: "PayPal history only — check/ACH payments not verified." Let the owner confirm before sending.

---

**QuickBooks AR includes internal or test accounts.**

Some setups include internal billing accounts or test records in AR. Before drafting, filter out customers whose email domain matches the owner's domain, and flag any customer name containing "Test," "Internal," or "Demo."

---

**Multiple overdue invoices from the same customer — send one email only.**

Never draft two separate reminders to the same customer in one batch. Consolidate all overdue invoices into one email with a total amount and a list of invoice numbers. Two emails to the same person in one batch looks disorganized and may trigger a spam filter.

---

**PayPal reminder send fails for customers without a PayPal account.**

PayPal reminders only work if the customer has an active PayPal account. If PayPal returns a send error, fall back to queuing a mail draft and report the fallback: "PayPal send failed for [customer] — queued as [mail app] draft instead." Do not silently drop the reminder.

---

**Stripe and QuickBooks may both carry the same invoice.**

If Stripe is enabled and a customer appears in both QuickBooks AR and Stripe overdue, it may be the same invoice in two systems. Match on invoice number first; if no number match, match on amount + due date. When uncertain, flag to the owner and send only one reminder rather than two.

---

**PayPal API returns 429 rate limit errors.**

PayPal's MCP connector rate-limits aggressively when the requested date window is wide. The most common cause is querying 14–30 days of transactions in a single call.

*Fix:* Always query with `transaction_status: S` (settled only) and a **7-day window** ending today. This is the default in the workflow.

*Retry pattern:* If a 7-day query returns 429, retry immediately with a **3-day window**. A narrower window reduces the response payload and usually succeeds.

*Fallback:* If the 3-day retry also returns 429, skip the PayPal cross-reference for this run entirely. Flag every customer in the batch as "PayPal unavailable — verify manually" in the summary table. Proceed with QuickBooks-only scoring. Do not silently drop the caveat — the owner needs to know the cross-reference was skipped before approving any sends.

---

**Airwallex invoice numbers match nothing in the ledger.**

Airwallex numbers its invoices itself (`INV-XXXX-0002` style). Its numbers do not match a ledger invoice, while the ledger invoice number stored in each invoice's `metadata` does. Match on `metadata` first. When an invoice has no `metadata` (subscription-generated invoices often do not), resolve `billing_customer_id` with `retrieve_billing_customer` and match on customer plus amount plus due date. Never put Airwallex's own number in a reminder as the invoice number; the customer's copy carries the ledger number.

---

**Airwallex voided invoices still report `payment_status: UNPAID`.**

A voided invoice keeps `payment_status: UNPAID`, so a list filtered on payment status alone includes invoices nobody owes. Always pass `status: FINALIZED` too (or drop any row whose `status` is `VOIDED`).

---

**Airwallex account name may not match the business name.**

`get_account_details` can return a legal name that does not match the owner's business while the account nickname does. Confirm the account by the nickname or identifiers before treating it as the wrong account; do not stop the run on the legal name alone.

---

**Airwallex cannot send a reminder.**

There is no send-reminder or notify tool on an invoice; Airwallex's own billing skill says the same ("no API to email invoices directly"). Every Airwallex-sourced reminder goes out through the owner's mail connector, or comes back as copy, with the invoice's `hosted_url` as the pay link. `hosted_url` only exists when `collection_method` is `CHARGE_ON_CHECKOUT`; an `OUT_OF_BAND` invoice may have only `pdf_url` — link that and tell the owner the customer will pay by bank transfer. `create_payment_link` does take a `shopper_email` that emails the link from Airwallex — do not use it here; the reminder is the owner's message, in the owner's voice, from the owner's mailbox.

---

**Two Airwallex connectors exist; the owner wants the production one.**

There are two: **airwallex** (production account, `mcp.airwallex.com/mcp`) and **airwallex-developer** (sandbox plus docs). The plugin declares the production one. Airwallex's own guidance is to take tool names from the connected server's tool list rather than assume them, so on first use confirm `list_billing_invoices`, `retrieve_billing_customer`, and `create_payment_link` exist by name and adapt if the production server names them differently. If the owner connected the developer connector by mistake, every figure is sandbox data: say so and stop.
