# Job Post Structure Guide

Use this structure for every job post. The goal is a posting that attracts strong,
self-aware candidates — not one that checks an HR box.

---

## Recommended Structure

### 1. Opening Hook (2–3 sentences)
Lead with the *why* — why this role exists, what problem it solves, or what
moment the company is in. This is what makes a candidate stop scrolling.

> Bad: "We are looking for an experienced marketing manager."
> Good: "We're doubling our go-to-market team this year and need someone to own
> how we show up in enterprise accounts — from first touch through renewal."

### 2. About the Company (3–4 sentences)
Brief, honest, specific. What does the company do, who do they serve, and why
does it matter? Avoid buzzwords. If the company has a notable milestone (funding,
growth rate, customer names), one sentence here earns trust.

### 3. About the Role (1 paragraph)
Describe what success in this role looks like 12 months in. What will this person
have built, shipped, or changed? This grounds the responsibilities that follow.

### 4. What You'll Do (bulleted list, 4–7 items)
Use action verbs. Start each bullet with what the person will *own*, not what
they'll *help with*. Avoid exhaustive laundry lists — prioritize the 4–7 things
that matter most.

### 5. What We're Looking For (2 sections)
**Required:**
- Keep this tight. Each line is a filter. Ask: "Would we reject a strong candidate
  who didn't have this?" If no, move it to preferred.
- Use "experience with" not "expertise in" where possible — it's less intimidating
  and still accurate.

**Preferred (nice to have):**
- Things that would make a candidate exceptional but aren't dealbreakers.

### 6. Compensation + Benefits (if provided)
List the salary range, equity if applicable, and 3–5 standout benefits. If comp
isn't provided by the user, omit this section entirely — don't invent a range.

### 7. How to Apply
One clear sentence. Link or email. No hoops.

---

## Writing Principles

**Inclusive language checklist:**
- Avoid "rockstar", "ninja", "guru", "hustle culture" signals
- Avoid unnecessary degree requirements if experience is a valid substitute
- Avoid gendered language
- Aim for a Flesch-Kincaid grade level of 10–12

**Length:** 400–700 words is the sweet spot. Under 300 feels thin; over 900 loses candidates.

**Tone:** Match the company's voice. A startup sounds different from a regulated enterprise.
Ask the user if unsure, or infer from any existing materials you've found.
