# Offer Letter Template

Use this as the base template for the offer letter .docx file.
Replace all `[BRACKETED FIELDS]` with actual values or leave them as placeholders
for the user to fill in. Mark any placeholder clearly so it's obvious what
still needs to be completed before sending.

> ⚠️ Legal reminder: This template requires review by qualified legal counsel
> before use. Employment law varies by jurisdiction. The default clauses below
> (at-will employment, FLSA exempt status, 401(k)) are US terms; outside the
> US they are placeholders for the equivalent local terms, not defaults.

---

## Template

---

[COMPANY LETTERHEAD / LOGO]

[DATE]

[CANDIDATE FULL NAME]
[CANDIDATE ADDRESS LINE 1]
[CANDIDATE ADDRESS LINE 2]
[CITY, STATE, ZIP]

Dear [CANDIDATE FIRST NAME],

We are thrilled to offer you the position of **<JOB TITLE>** at <COMPANY NAME>.
We were genuinely impressed by [a brief, specific, warm note about the candidate —
e.g., "your approach to the product design challenge and your thoughtful questions
about the team's roadmap"], and we believe you will be an outstanding addition to
our team.

**Position Details**

| | |
|---|---|
| Position Title | [JOB TITLE] |
| Department | [DEPARTMENT] |
| Reports To | [MANAGER NAME], [MANAGER TITLE] |
| Employment Type | [Full-Time / Part-Time] |
| FLSA Status | [Exempt / Non-Exempt] |
| Start Date | [PROPOSED START DATE] |
| Work Location | [OFFICE ADDRESS / Remote / Hybrid — specify days on-site if applicable] |

**Compensation**

Your starting base salary will be **<ANNUAL SALARY OR HOURLY RATE>**,
paid [bi-weekly / semi-monthly / monthly] in accordance with <COMPANY NAME>'s
standard payroll schedule.

[IF APPLICABLE — EQUITY]
You will be eligible to receive a grant of **<NUMBER> <shares or options>** of
<COMPANY NAME> [common stock / stock options] at the fair market value on the
date of grant, subject to approval by the Board of Directors and the terms of
the company's equity incentive plan. Your grant will vest over [VESTING SCHEDULE,
e.g., "four years with a one-year cliff"].

[IF APPLICABLE — BONUS]
You will be eligible to participate in <COMPANY NAME>'s annual bonus program,
with a target bonus of **<BONUS AMOUNT OR %>** of your base salary, subject to
company and individual performance.

[IF APPLICABLE — BENEFITS. Delete this whole section when the employer has
named no benefits program. A small business with none is common, and an
unedited paragraph promising one is a promise the owner did not make.]

**Benefits**

You will be eligible to participate in <COMPANY NAME>'s benefits program,
which includes [list 3–5 key benefits, e.g., medical/dental/vision insurance,
401(k) with employer match, paid parental leave, etc.]. Full details will be
provided during your onboarding.

**Conditions of Employment**

This offer is contingent upon:
- [Successful completion of a background check — delete if not applicable]
- [Satisfactory reference checks — delete if not applicable]
- [Verification of your legal right to work in [COUNTRY/JURISDICTION]]
- Your execution of <COMPANY NAME>'s standard Confidentiality and Intellectual
  Property Agreement (enclosed / provided separately)

**Employment At-Will**
[Include or delete depending on jurisdiction and employment type]
Your employment with <COMPANY NAME> is at-will, meaning either you or the
company may terminate the employment relationship at any time, with or without
cause or advance notice.

**Acceptance**

To accept this offer, please sign and return this letter by **<OFFER EXPIRATION DATE>**.
We've enclosed a copy for your records.

[DOCUSIGN ENVELOPE LINK — paste here before sending]

We are excited about the prospect of you joining <COMPANY NAME> and look forward
to welcoming you to the team. Please don't hesitate to reach out to [HR CONTACT NAME]
at [HR CONTACT EMAIL] if you have any questions.

Sincerely,

[HIRING MANAGER NAME]
[HIRING MANAGER TITLE]
<COMPANY NAME>
[DATE]

---

**Acceptance:**

I, [CANDIDATE FULL NAME], accept the offer of employment described in this letter
under the terms and conditions stated above.

Signature: _______________________________ Date: _______________

[CANDIDATE FULL NAME] (printed)

---

*⚠️ This template requires legal review before use in any employment context.
Compensation ranges, equity terms, and at-will provisions vary by jurisdiction
and should be reviewed by qualified legal counsel.*

---

## Field Reference

| Field | Description |
|---|---|
| [COMPANY LETTERHEAD / LOGO] | Replace with actual letterhead or remove |
| [DATE] | Date the letter is signed/sent |
| [CANDIDATE FULL NAME] | Full legal name |
| [JOB TITLE] | Exact title as posted |
| [DEPARTMENT] | Team or business unit |
| [MANAGER NAME / TITLE] | Direct manager |
| [PROPOSED START DATE] | Target start date |
| [ANNUAL SALARY OR HOURLY RATE] | Confirmed comp — verify with HR |
| [EQUITY FIELDS] | Delete entire section if no equity |
| [BONUS FIELDS] | Delete entire section if no bonus |
| [OFFER EXPIRATION DATE] | Typically 3–5 business days from send |
| [HR CONTACT] | Who candidate should call with questions |
| [DOCUSIGN ENVELOPE LINK] | Paste after uploading .docx to DocuSign |
