---
name: lead-triage
version: 0.1.1
description: >
  Scores inbound HubSpot leads by engagement signals, company fit, and urgency
  markers, ranks the ones worth a call today with talking points, drafts the
  follow-ups, and proposes calendar times for the owner to book. Use when the
  owner asks to prioritize, score, or rank leads, asks "who should I call
  first," or asks about their pipeline. An ask that wants the ranked leads
  turned into a call list with time blocked on the calendar routes to
  /call-list, which runs this skill first and then books the time.
---

# Lead Triage

## Quick start

Pull inbound leads from HubSpot, score them, and surface a ranked call list with talking points. Drafts follow-ups and proposes calendar slots — never sends or books without owner approval.

```
User: "prioritize my leads"
→ Pull contacts: lifecycle stage Lead or MQL, status ≠ Unqualified
→ Score each across engagement, company fit, urgency, recency
→ Return ranked list (size adapts to volume) with talking points
→ Offer to draft follow-ups and propose calendar slots
```

## Workflow

1. **Pull leads from HubSpot.** Fetch contacts with `lifecyclestage` = `Lead` or `MQL` and `hs_lead_status` ≠ `Unqualified`. Use the field list in [reference/hubspot-scoring.md](reference/hubspot-scoring.md). If HubSpot is unavailable — not installed, not connected, or erroring — do not stop. Say so plainly and run the "No HubSpot?" path at the bottom of this file: ask for a CSV export or a rough pasted list, and score that instead.
   - **Empty portal check.** If the pull returns zero contacts of any lifecycle stage, the portal is empty, not filtered wrong. Say so in one line, offer HubSpot's own setup (`manage_onboarding`, action `SET_GOAL`) or the "No HubSpot?" path, and do not diagnose lifecycle stages on a portal with nothing in it. The count is the test: `get_user_details` returns an `onboarded` flag, but a portal can report `onboarded: false` while holding hundreds of contacts, so the flag alone never decides this.

2. **Clarify if trigger is ambiguous.** If the user said only "pipeline" without a qualifier, ask: *"Quick pipeline overview (deal stages + total value) or prioritized call list?"* — then route accordingly. Do not score leads on a bare "pipeline."

3. **Score each lead.** Apply the four-dimension model in [reference/hubspot-scoring.md](reference/hubspot-scoring.md):
   - **Engagement** — email replies, opens, site visits in HubSpot (last 30 days only)
   - **Company fit** — industry and employee count vs. owner's ICP (default: any industry, 1–50 employees). Read these from the company associated with the lead, not from the contact record — see the scoring reference. When leads have no associated company and a lead-data connector (Apollo or Clay) is connected, the enrichment leg in the scoring reference fills industry and size from the lead's email domain. It is metered — say how many rows it would enrich and what that costs in credits, and run it only on the owner's yes for this run. Nothing enriched is written back to the CRM from here.
   - **Urgency** — lead age, stage duration, notes containing "urgent / ASAP / deadline / budget approved". The keyword check requires actually fetching note bodies via the contact → notes association — follow the "Fetch note bodies" section of the scoring reference; the note count alone cannot fire it.
   - **Recency penalty** — subtract points if last activity was <24 hours ago (already touched today)

   **Then check whether the scores actually separated.** If the highest and lowest composite differ by less than 10 points, the CRM has no signal to rank on. Do not present the order as a ranking — run the flat-score path in the scoring reference, say plainly that the signals are empty, and order by CRM facts instead. A false ranking sends the owner to call the wrong person.

4. **Build the ranked list.** Sort descending by composite score. Adapt list size to volume:
   - ≤10 leads → show all
   - 11–30 leads → show top 5
   - >30 leads → show top 8

   For each lead: name, company, score, one-paragraph talking point, last activity summary. If engagement signals are all >30 days old, flag: *"Engagement signals are stale — approach as cold outreach."*

5. **Offer follow-up drafts.** Ask: *"Draft follow-ups for any of these?"* If yes, write one email per selected lead in the owner's voice per [the shared voice profile](../../shared/voice-profile.md). If that file has no profile yet, follow its "When there is no sample" instruction — ask for three emails the owner was happy with; if they decline, draft plain and neutral and say the drafts are un-voiced. Never invent a personality. Show drafts; do not send. If Mail is unavailable, hand the drafts over in chat as subject plus body for the owner to paste — that is a complete outcome.

6. **Render the triage board as an artifact.** After the short chat answer — never instead of it — build an HTML page using the house artifact style (`../../shared/artifact-style.md`): a ranked table with each lead's composite score in mono, an urgency status pill per row (good / warn / critical), and a talking-points line under each lead. If the flat-score path fired, say so on the page and drop the pill colors to neutral.

7. **Offer calendar slots.** Ask: *"Propose call slots for any of these?"* If yes, check Calendar for open 30-minute windows in the next two business days (avoid slots with existing events ±15 min). Propose two options per lead. Never create calendar events without explicit owner approval. If Calendar is unavailable, ask the owner for two or three windows they can offer and use those instead of inventing times.

## Approval gates

- **Never send an email.** Draft only; owner sends from their inbox.
- **Never create calendar events until approved by the user.**
- **Never change lifecycle stage or mark a lead Unqualified** unless the owner explicitly asks.
- **Never include `Customer` or `Evangelist` lifecycle contacts** in the lead list.
- **If zero leads match the filter**, explain why and offer to check what lifecycle stages are in use — do not fabricate a list.

## Reference

- [reference/hubspot-scoring.md](reference/hubspot-scoring.md) — HubSpot field names, scoring weights, ICP defaults
- [reference/gotchas.md](reference/gotchas.md) — edge cases: stale data, zero leads, pipeline disambiguation, customer contamination
- [reference/examples/happy-path-triage.md](reference/examples/happy-path-triage.md) — worked output for a 7-lead list with draft and slot proposal

## Closing offer

End with one line on what the triage produced, then the most relevant next step with its trigger phrase — usually "call list" (`/call-list`) to add calendar blocks around the ranking. Up to two others when they fit: "write this outreach" (`outreach-composer`) or "update the CRM" (`crm-autopilot`). Never more than three, and never re-offer something the owner already declined this session.

## No HubSpot?

Paste or upload the lead list — a CSV export or even a rough list works. Scoring and talking points run the same; the ranked call list comes back as chat plus a file instead of writing to the CRM.

## Using a tool that isn't listed

The connectors named in this skill are the tested paths, not a wall. If the owner wants this flow to use a tool that isn't connected or listed, offer `build-connector` — it checks the connector directory first and connects through Zapier otherwise, never hand-building against a raw API. Once the connection exists, the tool joins this skill like any other optional connector, under the same approval gates.
