# Example: Happy-path triage — 7-lead list

7 leads → show all (≤10 rule). Owner ICP: SaaS, 10–50 employees.

---

## Ranked output

```
Here are your 7 leads, ranked by priority:

─────────────────────────────────────
1. Sarah Chen · Acme SaaS · Score: 78
   Last activity: 2 days ago (email reply)
   Sarah replied asking about API limits — evaluating for a 22-person team.
   Strong ICP fit. Lead is 12 days old (prime window). Open with her API
   question; offer a 20-min demo to walk through limits live.

2. Marcus Webb · Loop Analytics · Score: 64
   Last activity: 5 days ago (site visit)
   Visited pricing page twice this week, no reply to outreach. 31 employees,
   SaaS — good fit. Try a softer touch: share a case study instead of another
   demo ask.

3. Priya Nair · BuildFast · Score: 51
   Last activity: 9 days ago (email open)
   Opened the intro email, no reply. 18 days old — approaching stale. One
   more value-add touch (ROI one-pager) before deprioritizing.

[4–7 follow same format, scores 30–45]
─────────────────────────────────────

Draft follow-ups for any of these? (e.g., "draft for 1 and 2")
Propose call slots? (e.g., "find times for Sarah and Marcus")
```

---

## Follow-up draft — Sarah Chen

```
Subject: Re: API limits question

Hi Sarah,

Happy to answer the API limits question properly on a short call rather
than over email.

[Owner adds availability after booking]

Would that work?

[Owner name]
```
Draft shown. Not sent.

---

## Calendar proposal — Sarah Chen

```
Open 30-min slots (next 2 business days):
  • Thu Apr 25 · 10:00–10:30 AM
  • Thu Apr 25 · 2:00–2:30 PM
  • Fri Apr 26 · 9:00–9:30 AM

No events created — pick one and book it directly.
```
