---
name: marketing-monday
description: Delivers the weekly growth briefing as one merged read — whether the growth engine is working, what customers are saying in public and private, what competitors actually changed, and the three growth actions worth taking this week. The growth twin of the Monday brief, chaining growth-pulse and review-reputation and adding a web-native competitor scan, merged into a single page rather than three reports. Offers to run on a weekly cadence once, and sets it up on a yes. Use this whenever the owner wants a recurring or one-off growth check, including phrasings like "how's marketing doing," "growth check for the week," "give me my Monday growth brief," "what should I be doing about growth this week," "are we winning or losing out there," or "set up a weekly marketing update." Reach for it when the owner asks how the business is growing rather than how it is paying its bills.
---

Run the weekly growth briefing by chaining two skills — `growth-pulse` for whether the engine is working and `review-reputation` for what customers are saying — then adding a web-native competitor scan. The three parts feed one merged brief; this is not three reports stapled together.

Connectors: any one of PayPal, Shopify, or HubSpot is enough to run. Apollo, Clay, Mailchimp, Square, Stripe, and TikTok Ads each add a layer. TikTok Ads contributes the paid layer to Step 1 through growth-pulse: last week's spend, results, and cost per result beside the sales trend, reported as the platform's own claim next to the CRM's lead count, never blended (`../growth-pulse/reference/data_sources.md`). Mailchimp contributes the email channel to Step 1 (its `get_capabilities` call needs `user_request` and a `category`; `../../shared/connector-call-shapes.md`) — campaign analytics with revenue attribution and audience-growth numbers. It is read-only in this brief: nothing is drafted or sent from here, and its attributed revenue is reported as the email channel's own claim beside the platform and CRM numbers, never blended into one figure. With none of them, CSV exports and pasted reviews go in, and the competitor scan runs web-native with no connector at all.

Default window: the last 7 days for the pulse, the last 90 days for reviews, and since the last run for the competitor watchlist.

## Step 1 — Is the engine working (growth-pulse)

Trigger the `growth-pulse` skill workflow. Pull every connector in one parallel batch; a serial run is a wait nobody sits through twice.

**In:** whatever is connected, or exports. **Out:** channel trend, funnel conversion, campaign return, product performance, and sentiment — each with a status, and anything missing marked "n/a" rather than silently dropped.

**Handoff:** carry forward the single sentence that explains the period, plus the biggest drop-off in the funnel and any product carrying the whole trend. Do not carry the full five-view dashboard into the merged brief.

**No gate here.** The command was invoked; run it. Reading data is not an approval-worthy action.

## Step 2 — What customers are saying (review-reputation)

Trigger the `review-reputation` skill workflow.

**In:** public reviews, PayPal disputes, HubSpot tickets, complaint-language email threads, and pasted or exported reviews when nothing reads them directly. **Out:** three to five themes with verbatim quotes, reviews needing a reply, and customers who have gone quiet.

**Handoff:** carry forward the themes and the rating direction. Carry the drafted replies as a separate approval queue, not as brief content.

**Gate:** nothing posts publicly without the owner reading it first, one review at a time. This gate survives the chain intact — a merged brief does not become blanket approval to reply on the owner's behalf.

If the quiet-customer list is worth working, point at `/reactivate` rather than starting win-back drafts inside this brief.

## Step 3 — What competitors did (web research)

Run this leg inline — it needs no connector. Check the owner's saved watchlist of competitors (or ask for three or four names the first time, then save them) and scan public sources: their site and pricing pages, social and ad activity, job postings, and any press. Add HubSpot win-loss notes when HubSpot is connected.

**Out:** what changed, with observed facts and inferences labeled separately and everything dated. Never present an inference as an observation.

**Handoff:** carry forward only material changes. A quiet week is reported as a quiet week — three lines, no padding. That honesty is what makes the week something real happens land hard.

**Gate:** nothing acts on the intel. A price move or a campaign is the owner's decision.

## Step 4 — Merge into one brief

This is the step that makes the command worth having, so do not shortcut it.

The output is **one page**, not three sections handed over intact. Read the three inputs together and find where they explain each other. The connections that usually matter:

- Sentiment sliding while revenue holds is the early warning that shows up in revenue two months out.
- A competitor's price move against a product whose margin is already thin is a decision, not a note.
- Falling win rate with strong lead volume, plus review complaints about response time, is one story told twice.
- A quiet-customer list growing alongside a new competitor location is churn with a named cause.

Structure:

1. **Headline** — the one thing that matters this week, in a sentence
2. **How growth performed** — the numbers, each with its comparison
3. **What customers said** — themes with verbatim quotes
4. **What changed around you** — competitor moves, observed and dated
5. **Do these three things this week** — exactly three, ranked by size of impact

Every action needs what to do, the number from this brief that justifies it, and roughly what it is worth. Rank by impact, not by ease — Ray Okonkwo can judge what is easy; only the brief can tell him what is big.

If the honest answer is that nothing needs to change, say that. A brief that manufactures three actions every week trains the owner to ignore all of them.

## Step 5 — Offer the cadence, once

Offer to run this weekly. Ask once. On a yes, set the schedule and confirm the day and time. On a no or no answer, move on and do not ask again in the same run.

Each scheduled run compares against the previous one and rolls the baseline forward, because change only means anything against a baseline.

## Approval gates (must hold)

- No public review response posts without per-review approval.
- No win-back message sends from this command — that is `/reactivate`.
- No pricing or campaign action is taken on competitor intel. Recommend and stop.
- The cadence is set only on an explicit yes.
- If a connector fails, name it in the sources line and continue. A named gap is information; a silent one looks like good news.

## What not to do

- **Do not staple three reports together.** One merged brief with three actions at the end is the deliverable. If the output reads as a growth section, then a review section, then a competitor section with no connective sentence between them, it failed.
- **Do not pad a quiet week.** "Nothing material changed" protects the credibility of the week something did.
- **Do not invent attribution or a competitor move.** Both get repeated to other people.
- **Do not report CRM forecast value as revenue.** Deal values are hopes; invoices are facts.
- **Do not ask about the schedule more than once.**
- **Do not exceed three actions.** Four is a to-do list nobody works.
- **Do not read expenses or margin from the QuickBooks P&L summary.** Its `totalExpenses` can be zero against real rows; total the rows or `monthlyBreakdown` (`../../shared/quickbooks-report-traps.md`, Trap 2).

## Output

One page in chat, with the three actions last. Offer once to save it as a file or post it to Slack, then stop asking.

Also deliver the merged brief per the owner's stored output preference — never default to a markdown file. Check the `## Business context` block's `Output preference` (shared style guide rule, `../../shared/artifact-style.md`):

- **Visual artifact (the default):** render the brief as an HTML page in the house style. One page, mirroring the merge: growth stat tiles for the headline numbers, a sentiment-themes panel with verbatim quotes, the competitor-changes list dated and labeled observed vs. inferred, and a three-actions panel last. The chat summary stays — the artifact is additive, never the only copy.
- **docx / md / notion / canva preference:** deliver the same content in that form — a DOCX or markdown file, a Notion page created via the connector (named destination, never overwriting), or a Canva Doc created via the Canva connector (a new design each run, named with the date; tables become lists); fall back to the visual artifact if Notion or Canva is not connected — and say that is why.
- **Best for skill:** use the visual artifact — a weekly brief is scanned, not filed.

## Closing offer

End with one line on what was delivered — the week's headline and the three actions. Then offer the single most relevant next step with its exact trigger phrase, usually "win back quiet customers" (`/reactivate`) when the quiet-customer list is worth working. Offer at most two others drawn from the router's table, such as "what should I promote?" (`content-strategy`) or "who should I call?" (`lead-triage`). Three offers maximum, and never re-offer something the owner already declined this session.

## Using a tool that isn't listed

The connectors named in this skill are the tested paths, not a wall. If the owner wants this flow to use a tool that isn't connected or listed, offer `build-connector` — it checks the connector directory first and connects through Zapier otherwise, never hand-building against a raw API. Once the connection exists, the tool joins this skill like any other optional connector, under the same approval gates.
