---
name: month-end-prep
description: >
  Reconciles the accounting ledger (MYOB, NetSuite, QuickBooks, Xero, or Zoho
  Books) against PayPal, Shopify, Square, and Stripe settlements, flags
  transactions that need attention, suspicious duplicates, and missing
  receipts, then writes a plain-English P&L narrative and exports a close
  packet (xlsx + one-page PDF). This is the first link of the /close-month
  command; a request to close the month or the books routes there, and the
  command runs this skill before refreshing the forecast and distributing
  the packet. Use this skill directly only when the owner wants the
  reconciliation alone, with no forecast refresh and no distribution: "just
  reconcile, no packet," "what's missing from the books," "flag the
  duplicates and missing receipts," or "write the P&L narrative for this
  month."
---

# Month End Prep

## Quick start

Connect your bookkeeping ledger and at least one payment processor, then say "let's
close the month." Claude walks you through each step of the checklist, pausing for
your input at each gate before moving forward.

Any connected ledger runs the close. Each has a reference file for its reads and
its "needs attention" signal: [reference/quickbooks-reconcile.md](reference/quickbooks-reconcile.md),
[reference/xero-reconcile.md](reference/xero-reconcile.md),
[reference/zoho-books-reconcile.md](reference/zoho-books-reconcile.md); NetSuite and MYOB
are in [reference/v2_sources.md](reference/v2_sources.md). Ledgers are peers
(`../../shared/connector-neutrality.md`): if two are connected, ask which holds the
books being closed, read the other only for what it uniquely holds, and never sum a
figure across both.

Every amount is in the business's currency (`../../shared/currency-and-locale.md`).
The thresholds below (0.50, 0.01, 25) are in that currency.

If a connector is missing, Claude falls back to asking for a CSV export — it won't
silently skip a step.

## Workflow

Work through these steps in order. Each step has a completion state; don't advance
until the current step is settled.

### Step 1 — Agree on the target month

Ask the user which month to close. Default to the prior calendar month if they don't
specify. Confirm before pulling any data.

### Step 2 — Pull the ledger's P&L and register

Fetch:
- Profit & Loss report for the target month (revenue, COGS, gross margin, operating
  expenses, net income)
- The register, as the ledger's reference file defines it. QuickBooks: the
  transaction list, every income and expense line. Xero: bills, invoices, and the
  bank-transaction queue, with that scope stated in the packet. Zoho Books: invoices,
  expenses, and purchase orders, with the P&L itself coming from an export because the
  connector has no report endpoint.

Flag immediately, using the ledger's own "needs attention" signal:
- **QuickBooks** — uncategorized lines ("Uncategorized," blank, "Ask My Accountant")
  and its Needs Review flag
- **Xero** — bank lines still unreconciled at month end
- **Zoho Books** — the `uncategorized_transactions` count on each bank account

Present the count ("14 transactions need attention") and list them for the user to
resolve in the ledger before proceeding. Don't advance with open items unless the
user explicitly says "skip for now."

See [reference/quickbooks-reconcile.md](reference/quickbooks-reconcile.md),
[reference/xero-reconcile.md](reference/xero-reconcile.md), and
[reference/zoho-books-reconcile.md](reference/zoho-books-reconcile.md) for field
mappings and API notes.

### Step 3 — Pull payment processor settlements

Fetch settlement reports from PayPal, Square, Stripe, or Shopify — whichever are
connected — for the same calendar month.

**Check the bank feed first.** When a processor pays out through a bank feed, the
payout is already a ledger line and the question is whether it has been matched.
Find unreconciled bank lines naming a processor and list them per processor as the
action items before doing any CSV match. This applies to any ledger that carries a
bank feed with a reconciled state — the usual case in Xero, and QuickBooks bank-feed
lines when the connector exposes them. MYOB holds no bank side, and Zoho Books exposes
balances but no bank-transaction list, so a MYOB or Zoho Books close goes straight to
the CSV match below.

**Compare net to net, or every line looks broken.** The ledger records the net bank
deposit; the processor's report shows the gross sale. Match those directly and every
row shows a discrepancy the exact size of the fee. Use the processor's **net payout**
(gross minus fees) — see [reference/gotchas.md](reference/gotchas.md).

Match each settlement deposit against the ledger's bank deposit line:
- **Match** — amount and date agree within 2 days → mark as reconciled
- **Difference < 0.50** — rounding/fee; note but don't flag
- **Difference ≥ 0.50** — flag with the delta amount
- **Settlement exists, no ledger deposit** — flag as "missing in the ledger"
- **Ledger deposit exists, no settlement** — flag as "deposit not in processor data"

See [reference/paypal-settlements.md](reference/paypal-settlements.md) for settlement
report field mappings (PayPal, Square, Stripe) and
[reference/v2_sources.md](reference/v2_sources.md) for Shopify.

### Step 4 — Detect suspicious duplicates

Scan the register for likely duplicate charges or deposits. Flag a transaction as a
suspicious duplicate when **all three** match:
- Same amount (within 0.01)
- Same vendor or customer name
- Posted within 5 calendar days of each other

Scan what the ledger actually holds. In QuickBooks that is the transaction list,
with split rows grouped by transaction id first. In Xero a bill keyed twice makes two
unpaid documents and no bank line, so scan bills and invoices (same contact, same
total, within 5 days, both unpaid or one paid inside the window) rather than bank
lines — the mapping is in [reference/xero-reconcile.md](reference/xero-reconcile.md).
Zoho Books is the same shape: scan invoices and expenses as documents
([reference/zoho-books-reconcile.md](reference/zoho-books-reconcile.md)).

Present flagged pairs to the user. They decide whether each is legitimate (e.g., a
recurring weekly subscription) or a real duplicate to void.

**The 5-day window is a filter, not a guarantee.** It catches the same charge keyed
twice without drowning the owner in recurring weekly bills, but a real double payment
three weeks apart slips through. Say what was scanned ("repeats within 5 days"), and
widen the window for a vendor they're suspicious about rather than calling it clean.

See [reference/gotchas.md](reference/gotchas.md) for common false-positive patterns
and how to distinguish them.

### Step 5 — Receipts check

Check the ledger first: an attachment on the transaction counts as a receipt on file
(`AttachmentCount` in QuickBooks; `has_attachments` in Xero, returned only with
`include_line_items=true`; `has_attachment` on Zoho Books invoices and expenses). Then,
if the Desktop connector is available, scan the
receipts folder (ask the user for the path; default `~/Documents/Receipts`) for the
target month.

For each expense transaction above 25 with no attached document:
- Check for a matching receipt file (match by amount ± 0.50 and date within 3 days)
- **Matched** → note as "receipt on file"
- **Not matched** → flag as "missing receipt"

List missing receipts. The user can supply the file or mark as "receipt not required"
(e.g., a recurring auto-pay with no receipt).

If Desktop connector is not available, ask the user to confirm which expenses they have
receipts for — don't silently skip this step.

### Step 5a — Payroll cross-check

Runs only when a payroll connector is connected (Gusto or QuickBooks Payroll — peers,
whichever is connected). Otherwise skip it and say the packet carries no payroll column.

Pull what was actually paid in the month, totals only:

- **Gusto** — `list_payrolls` with `include=totals`, keeping the payrolls whose
  `check_date` falls in the target month. From each `totals`: `gross_pay`,
  `employer_taxes`, `employee_taxes`, `net_pay`. Then `list_contractor_payments` for
  the same date range with `group_by_date=true`, taking `total.wages` and
  `total.reimbursements`. Contractor totals cover US contractors only — say so in the
  packet footnote.
- **QuickBooks Payroll** — `qbo_payroll_get_company_last_payroll_run` for the most
  recent run; earlier runs in the month come from the payroll summary export.
  (Confirm before the first close.)

Cross-check against the ledger: net pay plus employer taxes plus contractor wages should
appear as the month's payroll expense lines. A difference above 0.50 is a reconciliation
item — usually a run posted to the wrong month, or a payroll journal not yet posted.

**Totals only, never people.** The packet carries the month's totals and the count of
runs. No employee name, rate, or per-person amount leaves the connector — that is
payroll data, and `payroll-prep` is where it belongs. See
[reference/v2_sources.md](reference/v2_sources.md) for the field mapping.

### Step 6 — Owner sign-off gate

Present a summary before going further:

```
Needs attention (uncategorized or unreconciled):  X of X resolved
Settlement discrepancies:                        X flagged, X resolved
Suspicious duplicates:                           X flagged, X cleared
Missing receipts:                                X outstanding
Payroll cross-check:                             matched / X difference / no payroll connector
```

Ask: "Ready to write the P&L summary and export the close packet?"

**Do not proceed to Steps 7–8 without explicit confirmation.**

### Step 7 — Write the P&L narrative

Write a plain-English summary of the month — the kind an owner would share with their
spouse or accountant, not a CFO memo. Aim for 150–250 words.

Structure:
1. **Headline** — one sentence: "March came in at AUD 12,400 net, up 6% from February." Currency code, never a bare symbol.
2. **Revenue** — what drove the number; name products, services, or customers if
   the data shows concentration.
3. **Gross margin** — whether it held, rose, or compressed, and the main reason why.
4. **Key expenses** — any line that moved more than 10% MoM or is outside the normal
   range; one sentence each.
5. **Bottom line** — net income vs. prior month; ask if they have a target to compare.
6. **Watch list** — 1–3 things to monitor next month.

Avoid jargon; define anything that isn't plain English ("MoM" = month over month).

See [reference/examples/pl-narrative.md](reference/examples/pl-narrative.md) for a
worked example.

### Step 8 — Export the close packet

Produce two files:

**`close-packet-[YYYY-MM].xlsx`** — three sheets, four when a payroll connector is connected:
- `P&L` — the ledger's P&L data, formatted
- `Reconciliation` — matched and flagged transactions side by side
- `Action Items` — any outstanding flags (uncategorized, missing receipts, etc.)
- `Payroll` — the Step 5a totals beside the ledger's payroll expense, with the delta

**`close-packet-[YYYY-MM]-summary.pdf`** — one page:
- Month and business name at the top
- Key figures (revenue, gross margin %, net income)
- The P&L narrative from Step 7
- Count of open action items, if any

Save both to the Desktop (or a path the user specifies). Confirm the file locations.

See [reference/close-packet-format.md](reference/close-packet-format.md) for column
specs and PDF layout details.

Also deliver the close as a page, per the owner's stored output preference —
never default to a markdown file. Check the `## Business context` block's
`Output preference` (shared style guide rule, `../../shared/artifact-style.md`):

- **Visual artifact (the default):** render the close as an HTML page in the
  house style — additive to the chat summary and the files, never a
  replacement. Revenue, gross margin percent, and net income are stat tiles
  with their month-over-month change as context lines; the reconciliation
  results are a table with tabular-nums amounts; each flag carries a status
  pill — good for reconciled, warn for missing receipts and uncategorized
  items, critical for unresolved settlement gaps and duplicates; the P&L
  narrative and the open-items checklist each get a panel.
- **docx / md / notion / canva preference:** deliver the same content in that
  form — a DOCX or markdown file, a Notion page created via the connector
  (named destination, never overwriting), or a Canva Doc created via the Canva
  connector (a new design each run, named with the date; tables become
  lists); fall back to the visual artifact if Notion or Canva is not
  connected — and say that is why. The packet xlsx and PDF keep their
  formats.
- **Best for skill:** use the visual artifact — the close is reviewed on
  screen before the packet goes to the accountant.

### Step 9 — After the close

Say in one line what closed and what is still open. Then offer the single most
relevant next step, plus at most two others nearby:

- "Cash forecast" runs `cash-flow-snapshot` off the freshly closed numbers.
- "Build me a report" runs `report-builder` to publish and distribute the packet.
- "Taxes" runs `/tax-prep` when quarter or year end is near — offered only when the
  business context says Country is US, since that chain's tax math is US federal.

Max three offers. Never repeat an offer the owner declined this session.

## Approval gates

- **Never run reconciliation on a month that has been filed.** Confirm the books are
  still open before pulling data.
- **Never void or modify a ledger transaction directly.** Surface flags; the owner
  makes changes in the ledger.
- **Always pause at Step 6** before producing outputs. Unresolved flags must be
  acknowledged or explicitly skipped.
- **Never reproduce per-person pay, SSNs, or bank numbers** in the close package
  beyond the journal totals (`../../shared/personal-data.md`).

## Graceful degradation

| Missing connector | Fallback |
|---|---|
| QuickBooks | Ask for **two separate exports** — the Profit & Loss report, and the Transaction Detail by Account report. One file will not carry both; asking for "a QB export" gets you one of them and a second round trip |
| Xero | Ask for **two exports** — the Profit and Loss report, and the Account Transactions report with all accounts selected — plus the unreconciled line count from the bank reconciliation screen, which no export carries |
| NetSuite or MYOB | Ask for the P&L and the transaction detail for the month as two exports; MYOB holds no bank balances, so the bank side comes from a statement |
| Zoho Books | Even when connected, ask for the **Profit and Loss** export (no report endpoint) and a **bank statement** (no bank-transaction feed); the register and the uncategorised count come from the connector. Not connected: add the Account Transactions export |
| Payment processor | Ask for a settlement CSV from the processor's website. It must include the fee column, not just the gross amount, or the net-to-net match in Step 3 can't be done |
| Payment processor connected but returns zero payouts for the period | Treat as a data gap, not a clean zero. Say the connector returned nothing for the month, ask for the same settlement CSV (fee column included), and name the gap in the report rather than reconciling against an empty set |
| Payroll connector (Gusto, QuickBooks Payroll) | Skip Step 5a. The packet has no Payroll sheet and the summary says "no payroll connector"; the ledger's payroll expense lines still appear in the P&L unchecked |
| Desktop (receipts) | Ask the user to confirm receipt status for each flagged expense |

## More sources

Read `reference/v2_sources.md` for the mapping:

- **Shopify** — settlement reconciliation as a first-class leg. Orders, payouts, and fees each land differently, and it's a common source of unexplained gaps
- **NetSuite** — a ledger of record, common at the larger end of the segment; reports and SuiteQL supply the P&L and register
- **Xero** — a ledger of record with its own register shape (bills, invoices, bank queue) and its own attention signal (unreconciled bank lines); mapped in `reference/xero-reconcile.md`
- **MYOB** — P&L and AR/AP balances; no bank balances, so the bank side of the close comes from a statement
- **Zoho Books** — a ledger of record with a document register (invoices, expenses, purchase orders), bank balances with an uncategorised count as the attention signal, and no report or bank-feed endpoints, so the P&L and the payout match come from exports; mapped in `reference/zoho-books-reconcile.md`
- **Ramp, Expensify** — card and expense detail, which closes the gap between what was spent and what was coded
- **Gusto, QuickBooks Payroll** — payroll actually run: gross pay, employer taxes, net pay, and contractor payments as month totals, so Step 5a reconciles the ledger's payroll expense against what was paid rather than what was planned. Totals only; no per-person data enters the packet

Same close sequence, same packet. More sources reconciled.

**QuickBooks summary fields lie.** Read `../../shared/quickbooks-report-traps.md` before quoting any total from a QuickBooks summary object: the AP aging summary nets vendor credits into its buckets and can show a negative overdue figure, and the P&L summary can report expenses as zero against real rows. Total the rows, or use the detail call.

## Reference files

- [reference/quickbooks-reconcile.md](reference/quickbooks-reconcile.md) — QB field
  mappings, API pagination, common data issues
- [reference/xero-reconcile.md](reference/xero-reconcile.md) — Xero register
  definition, unreconciled-line signal, document-level duplicate scan, attachments
- [reference/zoho-books-reconcile.md](reference/zoho-books-reconcile.md) — Zoho Books
  register definition, uncategorised-count signal, what needs an export
- [reference/paypal-settlements.md](reference/paypal-settlements.md) — settlement
  report structure for PayPal, Square, and Stripe
- [reference/close-packet-format.md](reference/close-packet-format.md) — xlsx column
  specs, PDF layout, file naming convention
- [reference/gotchas.md](reference/gotchas.md) — duplicate false positives, split
  transactions, partial-month edge cases
- [reference/examples/pl-narrative.md](reference/examples/pl-narrative.md) — worked
  P&L narrative example

## Using a tool that isn't listed

The connectors named in this skill are the tested paths, not a wall. If the owner wants this flow to use a tool that isn't connected or listed, offer `build-connector` — it checks the connector directory first and connects through Zapier otherwise, never hand-building against a raw API. Once the connection exists, the tool joins this skill like any other optional connector, under the same approval gates.
