# P&L Narrative — Worked Example

## Scenario

**Business:** Cascade Candle Co. — small DTC candle maker, primarily Shopify +
occasional local markets.

**Month:** March 2024

**Key figures:**
- Revenue: USD 18,400 (Feb: USD 15,200) → +21% MoM
- COGS: USD 7,360 (Feb: USD 5,776) → gross margin 60% (Feb: 62%)
- Net income: USD 4,150 (Feb: USD 3,100) → +34% MoM

**Drivers:**
- Spring collection launched March 8 — strong first two weeks
- Beeswax costs rose ~8% MoM from a new supplier
- Shopify fees higher due to volume; otherwise expenses flat

---

## Example narrative

> **March came in at USD 4,150 net — your best month yet, up 34% from February.**
>
> Revenue hit USD 18,400, driven almost entirely by the Spring Collection launch on
> March 8. The Lavender + Sage three-pack was your top seller, accounting for
> roughly a third of units. The last week of the month slowed after the launch
> buzz faded, which is normal — watch whether that holds in April.
>
> Gross margin dipped slightly to 60% (from 62% in February). The culprit is
> beeswax: your new supplier is running about 8% higher than your previous one.
> At current volume that's roughly USD 200/month — not alarming, but worth a
> conversation with them or a price comparison before next order.
>
> Expenses were otherwise flat. Shopify fees ticked up proportionally with
> sales, which is expected.
>
> **Watch list for April:** (1) Whether the post-launch slowdown stabilizes or
> continues. (2) Beeswax pricing — lock in a rate if you can. (3) You have
> USD 2,800 in deposits from the Petal & Bloom wholesale order that haven't
> shipped yet — those aren't revenue until delivery.

---

## What makes this narrative work

- Opens with the headline number, not a preamble
- Names a specific product ("Lavender + Sage three-pack"), not just "top sellers"
- Explains the margin compression in concrete dollars, not just percentages
- Watch list is specific and actionable, not generic ("keep an eye on expenses")
- Flags the deposit that isn't revenue yet — this is a common SMB blind spot
