---
name: outreach-composer
description: >
  Writes prospect outreach and follow-up sequences that sound like the owner
  wrote them, not like an AI did. Learns a voice profile from the owner's own
  sent mail, grounds every message in something specific about that prospect,
  builds the follow-up sequence behind it, queues every send for approval, and
  logs each touch to the CRM. Runs draft-only when no mail connector is
  available, so the copy can be pasted anywhere. Use this whenever the owner
  needs to reach out to prospects or customers — including phrasings like
  "write this cold email," "draft a follow-up," "reach out to these leads,"
  "what do I say to them," "I need a sequence for this list," "nudge the people
  who didn't reply," or "write it but don't make it sound like a robot." Reach
  for it whenever outreach copy is the deliverable, even for a single message.
---

# Outreach Composer

Write outreach the owner would actually send under their own name.

The single most repeated condition owners set is some version of "without sounding like a bot." Owners will not send copy that embarrasses them, so a message that reads as generated is worth nothing regardless of how well structured it is. Voice fidelity is the product here, not a finishing touch.

## Step 1 — Learn the voice before writing anything

Read [the shared voice profile](../../shared/voice-profile.md) first. If a profile already exists there, use it and skip to Step 2 — rebuilding it every time wastes the owner's patience and produces drift.

If there is no profile, build one from evidence:

- **Gmail or Microsoft 365** — pull 15 to 30 of the owner's own sent messages to customers and prospects. This is the best source by a wide margin. Confirm the mailbox is the owner's first (`../../shared/tenant-scope.md`); another tenant's sent mail would teach the wrong voice.
- **HubSpot** — logged emails and notes
- **Their website and any published writing** — weaker, but real
- **Pasted examples** — ask for three emails they were happy with

Then extract the specific, imitable traits: sentence length, greeting and sign-off habits, contractions, whether they use exclamation marks, how direct the ask is, what they call their own product, regionalisms, and the things they never do. Save the profile so every later run inherits it.

**Without any sample, say so and ask for three.** Writing in a guessed voice produces exactly the generic copy the owner is trying to avoid.

## Step 2 — Ground each message in something real

A personalized email is not one with the company name merged into a template. It is one that could only have been sent to that person.

For each prospect, find the specific hook. In order of strength:

1. The buying signal from `lead-finder` — a permit filed, a location opened, a role posted
2. A shared connection or customer
3. Something specific about their business the owner can genuinely speak to
4. A relevant result the owner produced for a similar customer

If no hook exists beyond category fit, write a shorter, plainly cold message and say it is cold. A fake-warm opener is worse than an honest cold one, because it reads as a mail merge and destroys credibility in the first line.

**Apollo or Clay, when connected, can fill in the contact and company detail that makes a thin hook usable** — role, tenure, company size, tech stack — the kind of specific that keeps a message from reading as generic. Enrichment data, not a hook on its own.

## Step 3 — Write the sequence

Read `reference/sequence_patterns.md` for structure by scenario. Defaults:

- **Cold outreach** — 4 messages over 3 weeks
- **Warm or referral** — 3 messages over 2 weeks
- **Post-meeting follow-up** — 2 messages over 10 days
- **Re-engagement of a quiet customer** — 3 messages over 4 weeks

Each message in a sequence must add something new. A follow-up whose entire content is "just bumping this" trains people to ignore the sender. Give every touch a fresh reason to exist: a different angle, a relevant result, a genuinely useful piece of information, or a clean close-out.

Length rule: first message under 120 words. Owners in this segment sell to people who read on their phone between jobs.

## Step 4 — Self-check against the slop test

Before showing anything, run every draft against `reference/slop_test.md`. It catches the specific patterns that make copy read as machine-written.

The fastest checks:

- Would the owner say this sentence out loud? If not, rewrite it.
- Could this message be sent to any other company with two words changed? If yes, it is not personalized.
- Does it open with a compliment about the prospect's business? Delete it — everyone does this and everyone recognizes it.
- Is there a phrase here the owner has never used in their life? Cut it.

This step is not optional and it is not a formality. It is the difference between copy that gets sent and copy that gets rewritten by hand, which is the outcome the skill exists to prevent.

## Step 5 — Present for approval

Show the full sequence before anything queues. Follow `reference/output_template.md`.

Present message one in full, then the rest of the sequence with subject lines and the angle each takes. Owners want to read the first one closely and skim the shape of the rest.

**Deliver per the owner's stored output preference — never default to a markdown file.** Check the `## Business context` block's `Output preference` (shared style guide rule, `../../shared/artifact-style.md`):

- **Visual artifact (the default):** an HTML page in the house style — one card per prospect or sequence, each message as a copy block so any single message can be copied and sent by hand.
- **docx / md / notion / canva preference:** deliver the same content in that form — a DOCX or markdown file, a Notion page created via the connector (named destination, never overwriting), or a Canva Doc created via the Canva connector (a new design each run, named with the date; tables become lists); fall back to the visual artifact if Notion or Canva is not connected — and say that is why.
- **Best for skill:** use the visual artifact — the copy blocks are the point.

Chat keeps the recap and the approval question in every case.

Then ask what to change. Expect edits — the first pass is a proposal, not a delivery. Fold every edit back into the voice profile, because a correction made once should not have to be made again.

## Step 6 — Queue sends, with approval, one gate at a time

Sending email under the owner's name is the highest-consequence action in this skill.

- **Never send without an explicit yes** for that specific batch
- **State exactly what will happen** before asking: how many messages, to whom, on what schedule, from which account
- **Never send to a contact marked "inferred"** without flagging it separately. Bounces at volume damage the owner's sending domain for months, and that damage reaches their real customer mail
- **Approval for message one is not approval for the sequence.** Confirm the follow-ups separately, or set them to draft and let the owner release each

**Mailchimp is a drafting destination, not a send route.** When it is connected, an approved
sequence can be saved into Mailchimp as campaign content for the owner to schedule there.
Three things govern that:

- **It cannot send.** Nothing this skill puts into Mailchimp goes out on its own. The owner presses send in Mailchimp.
- **Its planner refuses single campaigns.** Mailchimp's campaign planner only produces multi-channel plans — email plus SMS plus social. A one-off email is written here, in the owner's voice, and saved as content. Do not route a single message through the planner and do not report a refusal as a failure.
- **Do not assume you can read the audience list.** Treat the contact list as unavailable unless a call actually returns it. Build the recipient list from the CRM or the owner's own file, as today.

**Without a mail connector, run draft-only.** Produce the copy formatted to paste anywhere. This is a complete outcome, not a degraded one — plenty of owners prefer to send from their own client anyway.

## Step 7 — Log it

Log every touch to HubSpot when connected: what was sent, when, to whom, and where it sits in the sequence. Without a CRM, keep the record in a file so the next run knows who has already been contacted.

Contacting someone twice with the same opener is a visible, avoidable mistake.

## What not to do

- **Do not write before learning the voice.** Everything downstream depends on it.
- **Do not open with flattery about their business.** It is the single clearest tell.
- **Do not send a follow-up that says only "checking in."** Every touch earns its place.
- **Do not merge a company name into a template and call it personalized.**
- **Do not send anything without an explicit approval for that batch.**
- **Do not claim results the owner has not actually produced.** Invented case studies in outreach are a serious problem, not an exaggeration.

## After the send

The sequence is approved, queued or drafted, and every touch is logged. The natural next step is "update the CRM" — `crm-autopilot` keeps the next-step queue current as replies come in. Also nearby: "leads are going cold" (`speed-to-lead`) to catch the responses fast, and "find me customers" (`lead-finder`) when this list runs dry. Offer at most three, and skip any offer the owner already declined this session.

## Reference files

- [`../../shared/voice-profile.md`](../../shared/voice-profile.md) — the owner's voice, shared by every skill that writes in their name
- `reference/sequence_patterns.md` — structure and cadence by scenario
- `reference/slop_test.md` — the checklist that catches machine-written copy
- `reference/output_template.md` — how sequences are presented for approval
- `reference/gotchas.md` — the failure modes that get owners to stop using this

## Using a tool that isn't listed

The connectors named in this skill are the tested paths, not a wall. If the owner wants this flow to use a tool that isn't connected or listed, offer `build-connector` — it checks the connector directory first and connects through Zapier otherwise, never hand-building against a raw API. Once the connection exists, the tool joins this skill like any other optional connector, under the same approval gates.
