---
name: payroll-prep
description: >
  Gets payroll ready to run without anyone getting shorted: pulls timesheets
  from Gusto, QuickBooks Payroll, or an uploaded spreadsheet, totals regular,
  overtime, and PTO
  hours by person, flags every anomaly it finds — missed punches, overtime
  spikes, rate changes, mid-period hires and terminations, hours off the
  schedule — and stages the run for the owner to approve line by line before
  a dollar moves. Anomalies are always raised, never quietly corrected. Once
  the owner runs it, the journal posts to the ledger or goes to the
  bookkeeper. Reach for this whenever payroll comes up at all
  — "run payroll," "payroll is due," "check the timecards," "did everyone
  clock out," "how many hours did the crew put in," "why is payroll so high
  this week," "I need to pay the guys Friday" — and use it after
  cash-flow-snapshot when the owner is worried about whether payroll clears.
---

# Payroll Prep

Get the hours right before anyone gets paid.

Payroll is the finance workflow with the least room for error. A wrong invoice gets corrected next week. A wrong paycheck is a person who cannot cover rent, and it is the fastest way for an owner to lose a crew. Everything in this skill is built around that asymmetry: the machine assembles and checks, the owner decides.

## Step 1 — Fix the period before anything else

Confirm the pay period start and end dates, the pay date, and who is in this run. Getting the period wrong duplicates or skips a week of someone's pay, and it is a surprisingly easy mistake when a period straddles a month end.

Confirm the roster too: new hires who started mid-period, anyone terminated, anyone on leave. See `reference/timesheet_intake.md`.

## Step 2 — Pull the timesheets

**With Gusto connected**, first ask Gusto itself what stands in the way: call its payroll-blockers check (`list_payroll_blockers`) before building anything. If blockers come back, translate each into plain English — what it means, who fixes it, and where. For example: "check payments unsupported" means this company pays by paper check, which the integration cannot stage, so the owner runs that part in Gusto directly; "bank account not connected via Plaid" means the owner connects the bank in Gusto's settings; "hourly employees unsupported" can block at the account level even when this run is salaried-only. Blockers are a routing signal, not a failure — the run still gets built and validated here, and the deliverable becomes the run sheet with the blocker list riding along.

Then pull the period's inputs, each from its own tool. **Hours:** `list_time_records` for the pay period; read its `source` field before anything else. `native` returns shifts with clock-in, clock-out, and breaks; `third_party` returns timesheets from the company's time-tracking partner, and `get_time_sheet` gives the per-day line items for any one of them (it refuses native shift ids); `none` means Gusto holds no hours for this company, so the spreadsheet path below supplies them. **Leave:** `list_time_off_requests` for the period with `status: approved` — every approved day is paid as PTO or sick, never as worked, and a pending request is a flag, not a paid day. **Balances:** `get_time_off_balances`, which is what the "PTO beyond available balance" check in Step 4 reads against. **Rates and classifications:** the roster from `list_employees` with each person's compensations. Rates come from Gusto, never from a timesheet. Call shapes for these are in `../../shared/connector-call-shapes.md`.

**A missing punch the owner can fill.** When Step 4 flags a shift with no clock-out and the owner gives the real times, `record_time` writes them — only the times the owner stated, shown to them first, and as an `update` of the existing shift rather than a second entry. The parameters that refuse if missing (timezone, job on Gusto's own tracking, which id counts as the shift) and the one re-read trap (a contractor's confirmed hours come back with blank clock times; do not write again) are in the `record_time` row of `../../shared/connector-call-shapes.md`. Read that row before the call. This is the only way the skill ever changes a punch; an assumed time is never written.

**Then prove the source is returning its data before anything is staged.** Pull the roster (`list_employees`) and the schedules (`list_pay_schedules`). A company that reports a headcount while either list comes back empty, or a blockers call that errors instead of answering, is a payroll source that is connected but not delivering. Stop the staging path, say so in one line ("Gusto is connected but returned no employees or pay schedules, so I cannot stage a run against it"), and offer the spreadsheet path below. Never build a run from an empty roster, and never treat a green connection badge as proof the data is there.

**With QuickBooks Payroll connected**, pull the same fields from there. Two different failures look alike here, and the owner hears them differently. An **empty source** (Gusto's lists come back with no rows on a company that reports a headcount) is a data gap: say so and use the run sheet. A **self-contradicting source** is a tool defect: `qbo_payroll_get_company_payroll_readiness` answering `has_employees: false` and `run_payroll_ready: false` while `qbo_payroll_get_employees` on the same company returns a `total_count` of 50 cannot both be true. This is independent of how much data the company has. When that happens, use the employee list for the roster (it is the call that returned rows), do not stage a run while readiness says not ready, and say both numbers to the owner in one line so the contradiction is on record rather than hidden behind "not ready." Then take the spreadsheet path below with that roster: a validated run sheet the owner keys into QuickBooks Payroll is the outcome, the same as for an empty source. This is a first-class source, not a fallback. It carries the full employee roster with pay type, rate and frequency, employment status, and PTO policy balances; the pay schedule and its frequency; and the last completed run with per-employee gross pay, hours, and the tax lines. Where hours came from a timesheet the record says so, which is what the anomaly checks in Step 4 need.

Two cautions specific to this source. Employees carry an employment status separate from an active flag, so someone marked active can still be not-on-payroll or on paid leave; read both before putting anyone in the run. And a single employee can hold a dozen or more pay rates, most sitting at zero hours, so total from the rate that actually has hours against it rather than the first rate listed.

**Without either**, take an uploaded spreadsheet or CSV. This is a fully supported path — a validated run sheet the owner keys into their payroll provider is a complete outcome. Many small crews still run on a paper timesheet photographed at the end of the week, and that works too.

Normalize into one row per person per day: date, in, out, break, regular hours, overtime hours, PTO, and the job or class if the business tracks labor to jobs.

## Step 3 — Total the hours

Compute regular, overtime, double time, PTO, holiday, and unpaid time per person, then per crew, then for the run.

Overtime rules vary by state and by how the business classifies people, and getting them wrong underpays someone. Use the owner's stated rule, and when there isn't one, use the plain weekly-overtime default and say which rule you applied. `reference/anomaly_rules.md` covers the calculation edges — mid-week rate changes, multi-job days, and shifts crossing midnight.

**Never fill a missing punch with an assumed time.** A shift with a clock-in and no clock-out has unknown hours, and unknown hours is what gets reported.

## Step 4 — Flag every anomaly

This is the core of the skill. Run the full check in `reference/anomaly_rules.md` and surface everything it finds, each with the person's name, the date, and what specifically looks wrong:

- Missing punches and shifts with no clock-out
- Overtime above this person's normal pattern, with both numbers
- Zero hours for someone who normally works
- Hours well above what the schedule called for
- Rate changes since the last run
- Duplicate or overlapping entries
- PTO taken beyond the available balance
- Someone paid last period who is missing from this one
- A new person appearing with no hire record

**Flags go to the owner. They never get silently corrected.** A missed punch has a real answer that only the employee and the owner know, and a plausible guess in the middle of that becomes a wrong paycheck that looks correct on the report.

## Step 5 — Show the run before approving it

Present the run sheet: person by person, hours by type, gross pay, and every flag attached to the person it belongs to. Then the totals — total hours, total gross, employer taxes and contributions if available, total cash needed, and the pay date.

Compare against the prior period and explain any move over 10%. A payroll that jumped USD 4,000 has a reason, and the owner should hear it from this skill rather than find it in the bank balance.

If cash data is available, say whether the run clears. If it is not available, say that plainly instead of implying it is fine.

## Step 6 — Resolve the flags, one at a time

Walk the owner through each flag. For each: what was found, what it would mean if left as is, and what they want done. Record the answer and apply it.

Do not batch flags into a single "looks good?" question. Each one is a person's pay.

## Step 7 — The approval gate

**Nothing stages until the owner explicitly approves the run.**

State plainly before asking: number of people, total hours, total gross, total cash leaving the account, the pay date, and the count of any flags they chose to leave open.

Then ask. An owner who wants to skip this gate should be told, once and without lecturing, that it stays because a wrong run is not something they can take back after direct deposit lands.

With Gusto connected, stage the run: find the unprocessed payroll with `list_payrolls` filtered to `processing_statuses: unprocessed` and an `end_date` a few weeks ahead (its date filter is on the pay period, and a bare call can miss a period that has not ended yet), take the one with the nearest check date, read it with `get_payroll`, then write the approved hours, PTO, and any bonus lines with `update_payroll`. Two shapes matter and both are in `../../shared/connector-call-shapes.md`: values **replace** rather than add, so "give Maria five more hours" means sending her new total, shown to the owner as "40 → 45" first; and a payroll whose roster is not yet materialized takes one empty `update_payroll` call to populate it before the real one. Leave `run_payroll` alone — that is the owner's button, in Gusto. With QuickBooks Payroll connected, the connector holds the reads (roster, rates, schedules, readiness, last run) and no run-staging write, so the outcome there is the validated run sheet the owner keys in; that is what the connector holds today, not a lesser path. **The owner submits it** in either system. With neither, produce the validated run sheet for manual entry. If Gusto's blockers from Step 2 prevent staging through the connection, the validated run sheet plus the plain-English blocker list is the outcome — say so without treating it as a failure.

## Step 8 — Sync to the books

After the run is submitted, post the journal entry to the ledger: gross wages, employer taxes, and any labor allocated to jobs. Test the capability, not the logo: a connected ledger whose connector has no journal-write path cannot take the post, so say so in one line and hand the balanced entry to the owner or bookkeeper to key in — a complete outcome, not a failure. Confirm the amounts match what actually ran, not what was proposed — those differ whenever the owner edited something at the last step.

## What not to do

- **Do not guess a punch, a rate, or a classification.** Unknown hours get named with the person and the date.
- **Do not correct an anomaly silently,** even an obvious-looking one. The owner may know something you do not.
- **Do not submit payroll.** Stage it; the owner submits. `run_payroll` is never called by this skill. This holds for QuickBooks Payroll exactly as it holds for Gusto — a connected payroll system is not permission to run payroll.
- **Do not send a delta to `update_payroll`.** Its values replace. Compute the new total from `get_payroll`, show both numbers, send the total.
- **Do not write a punch the owner did not state.** `record_time` carries only times the owner gave, and only after they saw the entry.
- **Do not read a pay rate without checking the hours against it.** In QuickBooks Payroll one person can carry many rates with zero hours on most of them.
- **Do not bury flags in a summary.** Attach each one to the person it affects.
- **Do not batch the flag review.** One decision per person per issue.
- **Do not treat a missing connector as a blocker.** A spreadsheet in, a validated run sheet out, is a designed path.
- **Do not skip the prior-period comparison.** A large move with no explanation is the most useful warning available.
- **Do not stage a run from a payroll source that reports employees but returns none.** A connected badge is not data. Say the source is not delivering, and use the spreadsheet path.
- **Do not reproduce an employee's SSN, date of birth, home address, or bank or card number** in the run sheet, the chat, or any rendered page. Gusto and QuickBooks Payroll payloads carry them; read past them (`../../shared/personal-data.md`).

## Output

**Deliver the validated run sheet per the owner's stored output preference — never default to a markdown file.** Check the `## Business context` block's `Output preference` (shared style guide rule, `../../shared/artifact-style.md`):

- **Visual artifact (the default):** render the run sheet as an HTML page in the house style — headcount, total gross, and cash leaving the account as stat tiles, each person a row with hours and pay in tabular-nums, and a pill on every flag attached to the person it belongs to. Blockers, when Gusto reports them, get their own plain-English panel.
- **docx / md / notion / canva preference:** deliver the same content in that form — a DOCX or markdown file, a Notion page created via the connector (named destination, never overwriting), or a Canva Doc created via the Canva connector (a new design each run, named with the date; tables become lists); fall back to the visual artifact if Notion or Canva is not connected — and say that is why.
- **Best for skill:** use the visual artifact — this output is a sheet the owner approves person by person.

## After the run

The run is staged, the flags are resolved, and the books entry is posted. If cash was the worry going in, the natural next step is "can I make payroll" — `/plan-payroll` runs the forecast and the invoice chase in front of the next run. Also nearby: "cash forecast" (`cash-flow-snapshot`) to see what this run does to the next 30 days, and "taxes" (`/tax-prep`) when quarterly estimates or 1099s are coming due. Offer at most three, and skip any offer the owner already declined this session.

## Reference files

- `reference/timesheet_intake.md` — Gusto pull, spreadsheet upload, roster and period setup
- `reference/anomaly_rules.md` — every check, its threshold, and how it is worded
- `reference/run_sheet_format.md` — the run sheet layout and the totals block
- `reference/books_sync.md` — journal entry structure and job-cost allocation
- `reference/gotchas.md` — the mistakes that shortchange a person or double-pay a period

## Using a tool that isn't listed

The connectors named in this skill are the tested paths, not a wall. If the owner wants this flow to use a tool that isn't connected or listed, offer `build-connector` — it checks the connector directory first and connects through Zapier otherwise, never hand-building against a raw API. Once the connection exists, the tool joins this skill like any other optional connector, under the same approval gates.
