---
name: plan-payroll
description: Runs the payroll-confidence chain end to end — forecasts cash across the payroll window with cash-flow-snapshot, ranks and drafts overdue-invoice reminders with invoice-chase to close any gap, then assembles timesheets, flags every anomaly, and stages the run with payroll-prep. On Gusto the run is staged for the owner to submit; on QuickBooks Payroll, or with no payroll system, the last step is a validated run sheet the owner keys in. This chain never presses the payroll button. Builds on the ledger (MYOB, NetSuite, QuickBooks, Xero, or Zoho Books), with Gmail or M365, PayPal, Square, Stripe, and either Gusto or QuickBooks Payroll adding detail, and falls back to CSV and timesheet uploads. Use it whenever payroll is the worry, including "can I make payroll," "payroll is due Friday," "plan payroll," "will I have enough to pay the crew," or "I need to run payroll but money is tight." Accepts optional horizon and payroll-date arguments.
---

# Plan Payroll

Three skills in order: know payroll is covered, close the gap if it is not, then run it.

Owners do not ask two separate questions here. "Can I make payroll" and "run payroll" are one worry, and splitting them across two sessions is how a run gets keyed in at 11pm without anyone checking the bank balance first.

Parse arguments:

- `--horizon` (default `30`) — forecast window in days: 30, 60, or 90
- `--payroll-date` (optional) — the date payroll runs; defaults to the next scheduled pay date

## Step 1 — Is payroll covered? (cash-flow-snapshot)

Invoke `cash-flow-snapshot`. It owns the forecast math, the confidence bands, and the CSV fallback — do not rebuild any of it here.

- **Goes in:** the horizon and the payroll date.
- **Comes out:** a 30/60/90-day forecast, named risk flags, a chat summary, and an XLSX.

Say the verdict in one line before anything else: covered, tight, or short by a named dollar amount on a named date.

**Gate — where the chain goes next.** If payroll is comfortably covered, ask whether to skip the collection step and go straight to the run. If there is a gap, present it and wait for an explicit "see what we can collect" before Step 2.

## Step 2 — Close the gap (invoice-chase)

Invoke `invoice-chase`. It owns the ranking, the tone matching, and the send path per invoice type.

- **Goes in:** the gap amount and the date it lands, from Step 1.
- **Comes out:** ranked overdue invoices with a drafted reminder each, PayPal-issued invoices queued as PayPal sends and the rest as mail drafts.

Tie the ranking back to Step 1: show what gets collected inside the horizon and whether that actually closes the payroll gap. A reminder that pays in 45 days does nothing for a Friday run — say so.

**Gate — nothing sends without approval.** Drafts only until the owner says send, per reminder or as a batch they name.

## Step 3 — Stage the run (payroll-prep)

Invoke `payroll-prep`. It owns the period setup, the hour totals, the anomaly checks, and the books sync.

- **Goes in:** the pay period, the roster, and the cash verdict from Step 1.
- **Comes out:** a run sheet person by person, every anomaly flagged against the person it belongs to, totals, and the cash needed on the pay date.

Carry Step 1 forward instead of recomputing it. When `payroll-prep` reports whether the run clears, it uses the forecast this chain already produced, plus anything Step 2 is expected to collect.

**Gate — the flags, one at a time.** `payroll-prep` walks each anomaly separately. Do not collapse them into a single "looks good?" — each one is a person's pay.

**Gate — the run itself.** With Gusto connected, the run is staged in Gusto (`payroll-prep` writes the approved inputs with `update_payroll`; `run_payroll` is never called). With QuickBooks Payroll connected, the connector holds the reads and no run-staging write, so the outcome is the validated run sheet the owner keys in — what the connector holds today, not a lesser path. Staging holds only when the source actually returned a roster and a schedule: payroll-prep stops the staging path when a connected source reports employees but delivers none, and the chain then ends on the run sheet, stated plainly. **The owner submits it.** With neither, the deliverable is a validated run sheet for manual entry, and that is a complete outcome, not a degraded one. This includes when Gusto reports blockers — the run sheet inherits the blocker list from `payroll-prep`.

## Step 4 — Close the loop

One recap, in this order: the cash verdict, what was sent and to whom, the projected position if the reminders convert, and the staged run — headcount, total hours, total gross, cash leaving the account, pay date, and any flags left open.

Ray Okonkwo sees it in four lines: cash short USD 4,200 on the 15th, three reminders sent covering USD 6,800, two likely inside the window, run staged for 9 people at USD 18,340 with one missing punch still open on Marcus.

## Output

**Deliver the Step 4 recap per the owner's stored output preference — never default to a markdown file.** Check the `## Business context` block's `Output preference` (shared style guide rule, `../../shared/artifact-style.md`):

- **Visual artifact (the default):** render the recap as an HTML page in the house style — the cash verdict as the lead stat tile, the reminders sent and their projected collections in tabular-nums, and the staged run's totals with a pill on any flag left open. Projected cash is labeled projected.
- **docx / md / notion / canva preference:** deliver the same content in that form — a DOCX or markdown file, a Notion page created via the connector (named destination, never overwriting), or a Canva Doc created via the Canva connector (a new design each run, named with the date; tables become lists); fall back to the visual artifact if Notion or Canva is not connected — and say that is why.
- **Best for skill:** use the visual artifact — this output is one screen that answers "can I make payroll".

## Connector failures

If no ledger is reachable (MYOB, NetSuite, QuickBooks, Xero, or Zoho Books — whichever the owner uses), stop and say so by category — the forecast is the foundation of the chain. If a payment connector or the mail connector (Gmail or M365) fails, name it and continue with the rest. If the payroll system fails, fall to the run sheet path rather than aborting; the owner still gets a payroll they can run. When the run cannot be staged or synced into the books — blockers, missing write access — say so in the Step 4 recap and deliver the run sheet plus the journal-entry summary for the bookkeeper to key in; `payroll-prep`'s blocker check decides which path applies.

## What not to do

- **Do not submit payroll.** The chain stages; the owner submits. This holds even when the owner asks it to go ahead.
- **Do not send a reminder without approval.** Drafts until told otherwise.
- **Do not skip Step 1 because the owner asked to "just run payroll."** The cash check is thirty seconds and it is the reason this chain exists.
- **Do not recompute the forecast inside Step 3.** One set of cash numbers, from one place.
- **Do not batch the anomaly review.** One decision per person per issue.
- **Do not treat a missing payroll connector as a blocker.** The run sheet is a designed path. Check for QuickBooks Payroll before concluding there is no payroll source; a business on QuickBooks often has it without having Gusto.
- **Do not promise collected cash as if it landed.** Projected is projected; label it.
- **Do not reproduce anyone's SSN, date of birth, home address, or bank number** anywhere in the chain's outputs (`../../shared/personal-data.md`).

## After the chain

Payroll is covered, the reminders are out, and the run is staged for the owner to submit. The natural next step is "pay the bills" — `/pay-the-bills` handles the vendor side with the same cash picture on screen. Also nearby: "cash forecast" (`cash-flow-snapshot`) to watch the position as the reminders convert, and "close the month" (`/close-month`) when the period wraps. Offer at most three, and skip any offer the owner already declined this session.

## Using a tool that isn't listed

The connectors named in this skill are the tested paths, not a wall. If the owner wants this flow to use a tool that isn't connected or listed, offer `build-connector` — it checks the connector directory first and connects through Zapier otherwise, never hand-building against a raw API. Once the connection exists, the tool joins this skill like any other optional connector, under the same approval gates.
