---
name: report-builder
description: >
  Turns a plain-English description of a recurring report into a real, repeatable
  report — defines the metrics, pulls them from whatever data sources are
  connected, delivers a chat summary plus an XLSX workbook, and saves the
  definition so the same report reruns on demand or on a schedule. Handles
  anything from "sales by location versus last year" to AR aging to labor as a
  percentage of revenue. Works fully from an uploaded CSV or XLSX when no
  connector is available. Use this whenever the owner asks for a report,
  dashboard, KPI pack, metrics summary, or recurring numbers — including
  phrasings like "can you track this every week," "I need to see these numbers
  monthly," "build me a report on," "same report as last time," or "put together
  a KPI dashboard." Reach for it even when the owner names the metrics without
  using the word report.
---

# Report Builder

The owner describes a report once. You build it, run it, and save the definition so it never has to be described again.

Owners are pulling numbers out of three dashboards by hand and trying to find the story themselves. The job is to end that.

## Step 1 — Check for an existing definition

Before anything else, read `reference/saved_reports.md` and check whether this report already exists. Also check for a `report-definitions.md` in the working directory — that's where definitions land when the skill folder isn't writable (see Step 7).

If the owner says "same report as last time," "run the weekly one," or names a report you have a definition for, skip straight to Step 4 and run it. Re-interviewing someone about a report they already defined is the fastest way to make this skill feel broken.

If nothing matches, continue.

## Step 2 — Turn the description into a spec

Owners describe reports loosely: "every Monday, sales by location versus last year, AR aging, and labor percent." That sentence contains four separate decisions. Resolve them into a spec using the format in `reference/report_spec.md`:

- **Metrics** — each one named, with its formula and source
- **Grouping** — by location, product, customer, channel, rep
- **Comparison** — versus prior period, versus last year, versus target
- **Period** — the window each run covers
- **Cadence** — one-off, weekly, monthly, quarterly

Infer what you reasonably can. "Sales by location vs last year" gives you the metric, the grouping, and the comparison — don't ask about those. Ask only about what's genuinely ambiguous, and ask it in one batch rather than one question at a time.

The two questions worth asking almost every time:

- Which period does each run cover — calendar month, trailing 30 days, month-to-date?
- Is a number like "labor percent" measured against revenue or against total costs?

Getting these wrong produces a report that looks right and is quietly wrong, which is worse than asking.

## Step 3 — Confirm the spec, once

Show the resolved spec back in a compact block. Ask for one confirmation, then build. Do not walk the owner through the spec field by field — they described this in one sentence and expect one answer.

If they correct something, apply it and go. Do not re-confirm a second time.

## Step 4 — Pull the data

Dispatch every source call in a single parallel batch. See `reference/data_sources.md` for the metric-to-tool mapping.

Sources, tried simultaneously:

- **The ledger** — MYOB, NetSuite, QuickBooks, Xero, or Zoho Books, whichever is connected; peers per `../../shared/connector-neutrality.md`. P&L lines, revenue, expenses, AR aging, AP, class and location splits. MYOB is P&L, AR, and payables only, three financial years back. If two ledgers are connected, ask which is the source of record and take totals from that one
- **HubSpot** — deals, stages, owners, close dates, pipeline value
- **PayPal, Square, Stripe** — settlements, fees, refunds, transaction detail
- **Shopify** — orders, SKU-level revenue, fulfillment status
- **Ramp, Expensify** — card spend and expense detail. Both are read sources here; Expensify is read-only search

If a source errors or returns nothing, record it and move on. Never block the whole report on one bad connector.

**No connectors at all is a supported path, not a failure.** Ask for a CSV or XLSX export, read it, and build the identical report from the file. Say so plainly: "I don't see a connected data source. Export the sales report from your system and drop it here — I'll build the same report from that." Owners with tool sprawl live in this mode, and the report is just as good.

## Step 5 — Compute and sanity-check

Compute every metric named in the spec. Then check the results before showing them. Read `reference/gotchas.md` for the failure modes that actually happen.

The checks that catch real errors:

- **Period boundaries.** A partial current month compared against a full prior month always looks like a collapse. Either compare like-for-like or label the partial period explicitly.
- **Double-counting.** A Shopify order and its Stripe settlement are one sale. If both sources are connected, pick one as the revenue source and note which.
- **Empty groups.** A location with no sales this period should appear with a zero, not vanish. A disappearing row reads as a data problem.
- **Totals that don't tie.** If the grouped rows don't sum to the total, say so rather than publishing a number you can't defend.

## Step 6 — Deliver

Two artifacts, always, in this order.

**The chat summary comes first.** Follow `reference/output_template.md`. Lead with what changed and what it means, not with a table dump. The owner asked for a report because they want a decision, not a spreadsheet.

Writing rules, same as every reporting skill in this plugin:

- Numbers lead, words follow. Not "sales were strong" — "USD 43,200, up 8% versus last year."
- Every number carries its comparison. A figure with no baseline is a missed insight.
- Name the outlier. "Portland is down 22%, the only location below last year" beats "results were mixed."
- Three findings maximum in the summary. The workbook holds everything else.

**Then the XLSX.** One tab per metric group, a summary tab first, raw pulled data on a final tab so the owner can check your math. Build it with a script rather than by hand.

**Then the report page, per the owner's stored output preference — never default to a markdown file.** Check the `## Business context` block's `Output preference` (shared style guide rule, `../../shared/artifact-style.md`):

- **Visual artifact (the default):** render the report as an HTML page in the house style — each headline metric is a stat tile with its comparison as the context line; the grouped rows (by location, product, rep) are a table with right-aligned tabular-nums; any metric versus target carries a status pill (good on target, warn slipping, critical missed); the three findings open the page in their own panel; "n/a" sources go in one quiet footer line. Additive to the chat summary and the workbook, never a replacement.
- **docx / md / notion / canva preference:** deliver the same content in that form — a DOCX or markdown file, a Notion page created via the connector (named destination, never overwriting), or a Canva Doc created via the Canva connector (a new design each run, named with the date; tables become lists); fall back to the visual artifact if Notion or Canva is not connected — and say that is why. The XLSX still ships alongside.
- **Best for skill:** use the visual artifact — a report is read on screen and compared week to week.

## Step 7 — Save the definition

Append the spec to `reference/saved_reports.md` with the date it was created and the cadence. This is what makes the report recurring instead of one-off.

If that file can't be written — the skill folder is read-only in most installed runtimes — write the definition to `report-definitions.md` in the owner's working directory instead and say where it went. A definition that silently failed to save is the same bug as never saving it.

If the owner asked for a cadence, confirm it in one line: "Saved. I'll run this the first Monday of each month." Scheduling is a property of this skill — no separate command needed.

## After the run

One line: the report ran and the definition is saved. Then the single most relevant next step, with at most two others nearby:

- "The weekly pack, on schedule" runs `/report-pack` to wrap this in context on a cadence.
- "How's the business doing?" runs `business-pulse` for the picture around these numbers.
- "Cash forecast" runs `cash-flow-snapshot` when the report raised a cash question.

Max three offers. Never repeat an offer the owner declined this session.

## What not to do

- **Do not interview the owner about a report they already defined.** Check `saved_reports.md` first, every time.
- **Do not ask permission to pull data.** The skill was invoked. Run it.
- **Do not invent a number.** If a source returned nothing, write "n/a" and name the source. A plausible-looking guess in a report the owner forwards to their bank is a serious failure.
- **Do not lead with the table.** The summary is the product; the workbook is the appendix.
- **Do not treat "no connectors" as a blocker.** The CSV path is a first-class mode.

## Reference files

- `reference/report_spec.md` — the spec format, with worked examples
- `reference/data_sources.md` — metric to connector mapping, with fallbacks
- `reference/output_template.md` — exact structure for the chat summary and the workbook
- `reference/saved_reports.md` — stored report definitions, appended to over time
- `reference/gotchas.md` — the failure modes that produce confidently wrong reports

## Using a tool that isn't listed

The connectors named in this skill are the tested paths, not a wall. If the owner wants this flow to use a tool that isn't connected or listed, offer `build-connector` — it checks the connector directory first and connects through Zapier otherwise, never hand-building against a raw API. Once the connection exists, the tool joins this skill like any other optional connector, under the same approval gates.
