---
name: report-pack
description: Delivers the owner's custom recurring report pack on a set cadence — runs the saved report definition from report-builder, wraps it in a business-pulse snapshot so the numbers have context, and hands over one chat summary plus the workbook. Defined once, then delivered on schedule without being asked again. Runs on any single connected data source, or entirely from an uploaded CSV or XLSX. Use it when the owner asks for their report pack, their weekly or monthly numbers, "send me the usual report," "run my report pack," "set this up to come every Monday," or "I want these numbers on a schedule."
---

# Report Pack

Chain two skills so the owner's recurring numbers arrive on their own, with enough context to act on: `report-builder` for the pack itself, `business-pulse` for the surrounding picture.

Owners already have the report they want in their head. What they do not have is it showing up on Monday without them chasing it. That is the whole job here.

## Step 1 — The report pack (report-builder)

Invoke `report-builder`. It owns the spec, the data pull, the math, and the workbook — do not rebuild any of that here.

- **Goes in:** the owner's description of the pack, or the name of a saved one.
- **Comes out:** a chat summary, an XLSX workbook, and a saved definition.

`report-builder` checks its saved definitions first. If the pack already exists, it reruns without re-interviewing the owner. If it does not, it builds the spec and confirms it once.

**Gate — spec confirmation.** A brand-new pack gets one confirmation from the owner before it runs. A pack that already has a saved definition does not. Re-asking someone to describe a report they defined last month is the fastest way to make this command feel broken.

## Step 2 — The context snapshot (business-pulse)

After the pack runs, invoke `business-pulse` for the same period.

- **Goes in:** the period the pack covered.
- **Comes out:** cash, sales trend, pipeline, watch list, and the one thing needing attention.

The pulse is context, not a second report. It answers the question the pack always raises: the numbers moved, but is the business fine?

**No gate here.** Both steps are read-only. Nothing is sent, posted, or written to a ledger, so there is nothing for the owner to approve between them.

## Step 3 — Deliver as one thing

One message, in this order: the pack summary, then the pulse in two or three lines, then the workbook.

Ray Okonkwo at Okonkwo Mechanical gets his Monday pack — revenue by crew versus last year, AR aging, labor as a percent of revenue — and under it: cash at USD 61,400, two invoices past 60 days, one van still down. He reads both in ninety seconds and knows what Monday is.

Never send two separate deliverables. A pack and a pulse arriving apart is two things to read; together it is one briefing.

Render that briefing as one HTML artifact using the house artifact style (`../../shared/artifact-style.md`) — additive to the chat summary and workbook, never a replacement. The pack's headline metrics are stat tiles with their comparisons as context lines; the grouped report rows are a table with tabular-nums; the pulse context sits in its own panel below, its watch-list items carrying status pills (warn or critical); down sources named in one quiet footer line.

## Step 4 — Set the cadence, once

**Offer the schedule one time, after a run the owner found useful.** Not before — a cadence offered on a pack nobody has seen yet is a subscription pitch.

Ask it plainly: "Want this every Monday morning?" On a yes, save the cadence with the report definition in `report-builder` and confirm in one line: "Saved. This runs every Monday morning."

Then honor it. Every scheduled run repeats Steps 1 through 3 with no questions, no re-confirmation, and no cadence offer. A scheduled report that asks the owner anything has stopped being scheduled.

On a no, or on silence, drop it and never ask again.

On an interactive run only — never a scheduled one — close with one line on what was delivered, then the single most relevant next step and at most two others nearby:

- If the pack raised a cash question: "cash forecast" runs `cash-flow-snapshot`.
- If the pulse flagged overdue AR: "who owes me money" runs `invoice-chase`.
- To change what the pack tracks: "build me a report" runs `report-builder`.

Max three offers. Never repeat an offer the owner declined this session.

## Step 5 — Handle a thin run without stopping it

A scheduled run happens whether or not every connector is healthy. If a source is down, `report-builder` marks that metric "n/a" and names the source; the pack still ships.

**Never skip a scheduled delivery because data was incomplete.** A pack with one gap and a note is useful. A silent Monday reads as the plugin being broken, and the owner stops expecting it.

If the owner has no connectors at all, the CSV path is the pack. Ask once for the export, run the identical report from the file, and keep the cadence.

## What not to do

- **Do not re-interview the owner about a saved pack.** Check the saved definition first, every run.
- **Do not rebuild the report logic here.** `report-builder` owns the spec, the math, and the workbook.
- **Do not recompute the pulse numbers.** `business-pulse` owns them, so there is one set of figures.
- **Do not offer the cadence twice.** Once, after a useful run, then never again.
- **Do not ask anything on a scheduled run.** Scheduled means it arrives without the owner in the loop.
- **Do not skip a run because a connector failed.** Ship it with the gap named.
- **Do not deliver the pack and the pulse as two messages.** One briefing, one read.

## Using a tool that isn't listed

The connectors named in this skill are the tested paths, not a wall. If the owner wants this flow to use a tool that isn't connected or listed, offer `build-connector` — it checks the connector directory first and connects through Zapier otherwise, never hand-building against a raw API. Once the connection exists, the tool joins this skill like any other optional connector, under the same approval gates.
