---
name: restock
description: Turns what is actually selling into a reorder decision and gets it all the way into the books — computes sales velocity and conservative stockout dates per item, sizes the reorder, drafts the purchase order and the vendor email, and then stages the matching entry so the bill matches against the PO when it arrives. Flags the money sitting still too, so dead stock gets cleared instead of reordered. Runs on Shopify, Square, or an uploaded sales and stock CSV, and deepens with QuickBooks, Gmail or M365, Calendar, and NetSuite. No PO is sent and no vendor is emailed without approval. Use it when the owner says "what do I need to reorder," "am I going to run out," "restock," "we keep running out of filters," "draft a PO for my supplier," or "how much cash is sitting in the warehouse."
---

# Restock

Chain two skills so reordering ends in the books rather than in a forgotten email: `inventory-planner` decides what to buy, `ap-processor` stages what it will cost.

The gap this closes is small and expensive. The reorder gets figured out, the PO gets drafted, the email gets sent — and then nothing is recorded anywhere, so when the bill lands six weeks later nobody can tell whether the price or the quantity was right.

## Step 1 — Work out what to buy (inventory-planner)

Invoke `inventory-planner`.

- **Goes in:** sales history and stock on hand from Shopify, Square, or NetSuite, or an uploaded CSV of both.
- **Comes out:** 7-day and 28-day velocity per item, conservative stockout dates, a sized 60-day reorder with dollar costs, and a separate slow-mover list.

`inventory-planner` owns all of the math — the two velocity windows, the distortion handling, the lead-time comparison, the seasonality rule. Do not redo any of it here.

Two of its rules matter enough to name in the chain:

- **Zero-velocity items are never reorder candidates.** They come through as slow movers with the cash tied up in them. No sales means stop buying, not buy more.
- **An out-of-stock period is not zero demand.** It is suppressed demand, and treating it as zero under-orders the item forever.

**Gate — the buy list.** Show the total dollars and the count of items about to stock out before anything is drafted. The owner approves the list, trims it, or changes quantities. Every line carries its velocity, days of cover, lead time, quantity, and cost, so the decision takes a minute instead of a rebuild.

## Step 2 — Draft the PO and the vendor email (inventory-planner)

For the approved lines, `inventory-planner` drafts a purchase order per vendor and the email to go with it, written in the owner's voice.

**Gate — both wait for an explicit yes, separately from Step 1.** Approving the buy list is agreeing on what to order. Sending the PO is committing the money and spending the vendor relationship. State the vendor, the line items, and the total before asking.

Without a mail connector (Gmail or Microsoft 365) connected, the PO and the email are files the owner sends by hand. That is a complete outcome.

## Step 3 — Leave a record the future bill can match against

Two different things happen here, and it matters which skill owns which.

**`inventory-planner` keeps the purchase order itself.** The approved PO is its document — vendor, line items, quantities, prices, expected date. It is saved and handed to the owner in Step 2, and that is the record of what was ordered.

**`ap-processor` takes the coded memo, not the PO.** Hand it the vendor, the PO number, the total, the expected date, and the account, class, and job the spend belongs to. `ap-processor` does not create purchase orders in the ledger — it reads them when a bill arrives, to run the three-way match of bill against PO against receiving ticket. What it needs from this step is a coded record sitting where that match will look for it.

- **Goes in:** vendor, PO number, total, expected date, and the coding.
- **Comes out:** a coded memo filed against the vendor, so when the bill lands in six weeks the price and the quantity can be checked against what was actually approved.

**Gate — the coding approval.** This is `ap-processor`'s own gate and it holds here. Nothing is written to the ledger until the owner says yes, and nothing lands as a bill and never as a payment. **No money moves in this command at all** — paying for what arrives is `/pay-the-bills`.

If a code is uncertain on a new vendor, `ap-processor` asks rather than guessing. One question now beats a miscoded year.

Without a ledger connector, the coded memo comes out as an import file and a summary alongside the PO. The three-way match still happens later, by hand, against a record that exists.

## Step 4 — Make it a rhythm

Ray Okonkwo runs Okonkwo Mechanical off a parts shelf he checks when something is missing, which is always too late. With Google Calendar connected, offer once — after a restock the owner found useful — to put a recurring block on the calendar for the reorder decision.

This works far better as a rhythm than as a fire drill. Offer it once. On a no or on silence, drop it.

## Fallback path

A sales CSV plus a stock count is a fully supported input. Many businesses count on a clipboard, and that is legitimate data. Velocity, stockout dates, reorder sizing, the PO, and the vendor email all come out the same. The books entry becomes an import file.

## What not to do

- **Do not send a PO or a vendor email without approval.** One spends money, the other spends goodwill.
- **Do not treat the buy-list approval as approval to send.** Two gates, two decisions.
- **Do not reorder a zero-velocity item.**
- **Do not size a reorder without subtracting what is already inbound.** Double-ordering a slow item buries cash for years.
- **Do not invent a velocity, a lead time, or a stockout date.** Too little history is reported by SKU.
- **Do not pay anything here.** POs are staged, not paid. Payment is `/pay-the-bills`.
- **Do not report units without dollars.** The owner is deciding about cash, not pieces.

## Output

**Deliver the reorder plan per the owner's stored output preference — never default to a markdown file.** Check the `## Business context` block's `Output preference` (shared style guide rule, `../../shared/artifact-style.md`):

- **Visual artifact (the default):** render the plan as an HTML page in the house style — total committed as the lead stat tile in dollars, each SKU a row with velocity, stockout date, and reorder size in tabular-nums, and a pill on anything already inbound. The PO documents and any import file ride along as working files, not second deliverables.
- **docx / md / notion / canva preference:** deliver the same content in that form — a DOCX or markdown file, a Notion page created via the connector (named destination, never overwriting), or a Canva Doc created via the Canva connector (a new design each run, named with the date; tables become lists); fall back to the visual artifact if Notion or Canva is not connected — and say that is why.
- **Best for skill:** use the visual artifact — this output is a buy decision, not prose.

## After the run

The POs are out and a coded record is waiting for the bills to match against. When those bills land, the natural next step is "pay the bills" — `/pay-the-bills` runs the match, the cash check, and the payment gate. Also nearby: "cash forecast" (`cash-flow-snapshot`) to see what the committed orders do to the next 60 days, and "close the month" (`/close-month`) when the period ends. Offer at most three, and skip any offer the owner already declined this session.

## Using a tool that isn't listed

The connectors named in this skill are the tested paths, not a wall. If the owner wants this flow to use a tool that isn't connected or listed, offer `build-connector` — it checks the connector directory first and connects through Zapier otherwise, never hand-building against a raw API. Once the connection exists, the tool joins this skill like any other optional connector, under the same approval gates.
