---
name: tax-prep
description: Prepares tax materials as a two-link chain — month-end-prep confirms the books are closed and reconciled first, then tax-season-organizer calculates the quarterly estimated payment or builds the year-end 1099-NEC list and accountant packet from those closed numbers. Requires a ledger (MYOB, NetSuite, QuickBooks, Xero, or Zoho Books); uses Gusto, PayPal, and Stripe when connected, else CSV upload. US federal tax math; a non-US business gets the closed-books packet. Prep material for a CPA, never tax advice, nothing filed. Trigger on "quarterly taxes," "estimated tax payment," "how much should I set aside," "1099s," "1099-NEC," "W-9s," "year-end tax prep," "get my books ready for my accountant," any phrasing that suggests a tax deadline is coming, or a question about net profit or YTD income that sounds like worry about a tax bill. An owner who says the period's books are already closed routes to tax-season-organizer directly.
---

Run the tax chain. Books first, then tax materials. The dependency is not optional — an estimate calculated on unreconciled books is a number the owner will send to the IRS.

Parse arguments:
- `--mode` (default: infer from the date — Oct through Jan defaults to `both`, otherwise `quarterly`) — `quarterly`, `1099`, or `both`
- `--year` (default: current year)

**Framing:** open every deliverable with "Prepared for review by your accountant — not tax advice."

**A ledger is required** — MYOB, NetSuite, QuickBooks, Xero, or Zoho Books, whichever is connected (`../../shared/connector-neutrality.md`). Without one, ask for a P&L export and a payee-level payment export before starting.

**Check the country before Step 1.** Read `Country` from the `## Business context` block (`../../shared/currency-and-locale.md`). The tax math in Step 2 is US federal. If the business is not in the US, say so in one line, run Step 1 so the books are closed, and hand the owner the closed-books packet for their accountant in place of a US estimate or 1099 list. Do not run the US calculation.

**Expensify, when connected, is read-only and adds one thing worth having:** the expenses with
no receipt attached. Surface that total and count alongside the estimate — an unsubstantiated
deduction is the item the accountant will ask about first, and it is cheaper to find now than
in April.

## Step 0 — Confirm the mode

If `--mode` was not given, state the inferred mode in one line and let the owner redirect: "It's late January, so I'll prepare both the Q4 estimate and your 1099 list. Want something different?" Do not run a discovery interview — the owner typed /tax-prep.

## Step 1 — Books first (month-end-prep)

Run `month-end-prep` over the periods the tax work depends on: year-to-date through the last completed quarter for `quarterly`, the full tax year for `1099`.

**Verify before you re-close.** Check whether each month in scope is already closed — reconciled, no open flagged items, packet produced.

- **Already closed** → verify only. Confirm the reconciliation stands, confirm nothing was posted after the close, and say so in one line: "March through June are already closed and still reconcile. Moving to the estimate." Do not re-run the full close on a month the owner finished last week.
- **Not closed** → run the close for the open periods. `month-end-prep`'s own Step 6 sign-off gate holds.
- **Partially closed** → close only the open months and verify the rest.

**In:** the periods in scope. **Out:** reconciled YTD net income, reconciled vendor and contractor payment detail, and a list of anything still unresolved.

### The gate before Step 2

Do not calculate anything until the books in scope are settled. If items are still open, say what they are and what they do to the tax number:

> "Eleven transactions are still uncategorized, totalling USD 6,800. Until those are coded, your estimate could be off by roughly USD 1,500 either way. Categorize them, or tell me to proceed and I'll state it as an assumption."

If the owner proceeds anyway, that becomes a stated assumption in the deliverable — not a footnote.

## Step 2 — Tax materials (tax-season-organizer)

Run `tax-season-organizer` in the chosen mode, using only Step 1's reconciled figures.

- **In:** closed-books YTD net income (quarterly path) or reconciled payee-level payment detail (1099 path).
- **Out:** the estimated-payment breakdown with due date and full assumptions table, or the 1099-NEC candidate list with W-9 status and the missing-W-9 action list — or both.
- **Gate:** none for producing the packet. Nothing is filed, ever.

When both modes run, do 1099 prep first — it generates the action items with the earliest deadline — then the quarterly estimate.

Say where the number came from: "This estimate is built on closed books through June 30, not the raw register." That sentence is what makes the chain worth running.

Example, Okonkwo Mechanical: "Q3 estimate: USD 7,240, due September 15. Built on USD 92,000 YTD net through the June close. Assumes a 22% bracket and sole proprietorship — confirm both with your accountant."

## What not to do

- **Do not calculate a tax number off unreconciled books.** That is the entire reason this is a chain.
- **Do not re-close a month that is already closed.** Verify it and move on.
- **Do not give tax advice.** Every output is prep material for a CPA and says so in its header.
- **Do not hide an assumption.** Bracket, business type, excluded state taxes, deductions not applied — list them all so the accountant has the levers.
- **Do not merge payees automatically.** "John Smith" and "John A. Smith" get flagged for a human.
- **Do not file anything, ever.**

## Output

**Deliver the accountant packet per the owner's stored output preference — never default to a markdown file.** Check the `## Business context` block's `Output preference` (shared style guide rule, `../../shared/artifact-style.md`):

- **Visual artifact (the default):** render the packet cover as an HTML page in the house style — the estimate as the lead stat tile with its due date, the assumptions table, and the accountant checklist as rows. Open with the not-tax-advice line. The packet documents themselves keep their formats.
- **docx / md / notion / canva preference:** deliver the same content in that form — a DOCX or markdown file, a Notion page created via the connector (named destination, never overwriting), or a Canva Doc created via the Canva connector (a new design each run, named with the date; tables become lists); fall back to the visual artifact if Notion or Canva is not connected — and say that is why.
- **Best for skill:** use the visual artifact — this output is a review page for the owner before it goes to the accountant.

End with a next-steps checklist for the accountant: missing W-9s to collect, assumptions to verify, open book items that could move the number, and the deadlines to hit.

Then one short close: the packet is ready for the accountant, built on closed books. The natural next step is "cash forecast" — `cash-flow-snapshot` shows whether the estimated payment clears on its due date. Also nearby: "close the month" (`/close-month`) to keep the next quarter's estimate on reconciled numbers, and "build me a report" (`report-builder`) to track the tax set-aside over time. Offer at most three, and skip any offer the owner already declined this session.

## Using a tool that isn't listed

The connectors named in this skill are the tested paths, not a wall. If the owner wants this flow to use a tool that isn't connected or listed, offer `build-connector` — it checks the connector directory first and connects through Zapier otherwise, never hand-building against a raw API. Once the connection exists, the tool joins this skill like any other optional connector, under the same approval gates.
