---
name: tax-season-organizer
description: >
  Prepares tax-season materials for the owner's accountant, not tax advice.
  US federal tax; a non-US business gets its closed-books packet instead. Two
  modes: (1) quarterly estimated tax from YTD net income in the ledger (MYOB,
  NetSuite, QuickBooks, Xero, or Zoho Books); (2) year-end 1099 prep, scanning
  the ledger, PayPal, and Stripe for contractors paid over USD 600 into a
  1099-NEC list with missing W-9 flags.

  Any tax request routes first to /tax-prep, which confirms the books are
  closed and reconciled before running this skill. Use this skill directly
  only when the owner says the period's books are already closed: "books are
  closed, now do the 1099s," "run the quarterly estimate off the closed
  numbers," or "just the contractor W-9 list."
---

# Tax Season Organizer

> **Framing:** This skill produces prep material for a CPA, not tax advice. Say so early
> and state every assumption explicitly so the accountant can adjust.

## Quick start

Determine which mode the user needs, pull the relevant data, calculate or compile,
and deliver a structured document the accountant can work from directly.

```
User: "what do I owe for estimated taxes this quarter?"
→ Pull YTD P&L from QuickBooks
→ Calculate estimated federal income tax + SE tax
→ Subtract payments already made this year
→ Show Q-specific amount due with due date and assumptions stated
→ Output: "Estimated Q2 payment due June 16: USD X — see full breakdown below"

User: "I need to send out 1099s"
→ Pull all contractor/vendor payments from QuickBooks + PayPal + Stripe
→ Identify contractors paid ≥ USD 600 YTD
→ Flag records missing W-9 / EIN
→ Output: 1099-NEC candidate list + missing W-9 action list
```

## Step 0 — Check the country first

Both paths below are **US federal tax**: self-employment tax, the federal bracket table, 1099-NEC and W-9. Before choosing a mode, read `Country` from the `## Business context` block (rule: `../../shared/currency-and-locale.md`). If it is absent, ask.

- **US** → continue to Determine mode.
- **Anything else** → say so in one line and stop the US math: *"The quarterly-estimate and 1099 paths here are built for US federal tax. Your books are in the UK, so I'll get your closed-books packet ready for your accountant instead of a US estimate."* Then offer `/close-month` for the periods in scope. Do not run a US calculation on a non-US business, and do not relabel one as a generic estimate.

Every amount in the output is in the business's currency code; the USD 600 line is US law and is named as such.

## Determine mode

Read the user's message and context to decide which path applies:

- **Quarterly estimate** — keywords: estimated payment, quarterly taxes, how much to set aside, safe harbor, Q1/Q2/Q3/Q4
- **Year-end 1099 prep** — keywords: 1099, 1099-NEC, year-end, contractors, W-9, send 1099s, file 1099s
- **Combined** — some users will ask "year-end summary" and need both. Run quarterly last; run 1099 prep first since it drives the most action items.

If the intent is ambiguous, ask: "Are you looking at your estimated tax payment for this quarter, or are you preparing 1099s for your contractors — or both?"

---

## Path 1: Quarterly estimated tax

### 1. Pull YTD financials

Use the connected ledger (MYOB, NetSuite, QuickBooks, Xero, or Zoho Books — peers, per `../../shared/connector-neutrality.md`) to pull a Profit & Loss report from January 1 of the current year through the last day of the most recently completed quarter. Capture:
- **Gross revenue** (total income)
- **Total expenses** (operating expenses, COGS, etc.)
- **Net ordinary income** = revenue − expenses

If no ledger is connected, ask the user to upload a P&L as CSV or paste the key numbers. For field names and query approach per ledger, see [reference/connector-queries.md](reference/connector-queries.md).

### 2. Ask about prior estimated payments

Before calculating, ask: "How much have you already paid in estimated taxes so far this year?" If the user doesn't know, note that you'll calculate total liability — they can subtract payments themselves or check with their accountant.

### 3. Calculate estimated liability

See [reference/calculation-assumptions.md](reference/calculation-assumptions.md) for the full math and the assumptions table you must include in output.

**First, annualize.** The math runs on projected full-year net profit, not YTD:
`annualized net = YTD net ÷ months elapsed × 12`. Show both, labeled. Seasonal
business: ask rather than straight-lining.

Short version, all six steps running on **annualized** net profit:
1. **SE tax** = annualized net profit × 0.9235 × 0.153 (then halve it — the deductible half offsets income)
2. **Adjusted net** = annualized net profit − (SE tax / 2)
3. **Federal income tax** = apply the bracket rate appropriate to the user's business type and estimated annual income (default to 22% unless the user tells you their bracket; note this assumption explicitly)
4. **Total annual liability** = federal income tax + SE tax
5. **Quarterly payment** = (total annual liability − payments made) ÷ quarters still ahead
6. **Safe harbor check** — note whether the user should verify against prior-year tax (100% of prior year, or 110% if AGI > USD 150k)

**If a due date has already passed unpaid**, name it and show the catch-up on its own
line, separate from the next payment. Penalty and interest go to the accountant — flag
that they apply, never estimate them. With no quarters left, it is due with the return.

### 4. State assumptions and deliver output

The full section-by-section document structure is in
[reference/output-formats.md](reference/output-formats.md).

Two things that are not negotiable: the **tax year appears in the header**, and the
**Assumptions section lists every assumption** — bracket rate, business structure, state
taxes excluded, deductible SE half, and the deductions not applied. The accountant adjusts
from those levers, so leaving one out costs them a rebuild.

---

## Path 2: Year-end 1099 prep

### 1. Pull contractor payments from all sources

Query each connected source for **all payments made to individuals or businesses for services** in the tax year. Do not include payments for goods, refunds, or internal transfers.

**The ledger — try the live connector first, fall back to a CSV export.** QuickBooks
may return only category-level totals with no payee breakdown, in which case you need the
user to export a Transaction List by Vendor. Xero supplies bills and payments by contact,
and a 1099 report summary for US organisations. The detection logic, the exact wording to
ask with, and the column mapping per ledger are in
[reference/connector-queries.md](reference/connector-queries.md).

**PayPal:** Pull all "Goods & Services" payments sent. Note: PayPal issues its own 1099-K to contractors above the threshold — flag these separately in output so the accountant can determine whether a 1099-NEC is also needed.

**Stripe:** Pull all transfers/payouts made to external parties. Same 1099-K caveat as PayPal applies.

**Square:** holds no payments to external parties through the connector (payouts go to the owner's own bank; contractor pay is in Square Payroll, which it does not reach). Name it as a source with nothing to contribute rather than dropping it silently; the 1099-K note applies to the business's own receipts. Detail in [reference/connector-queries.md](reference/connector-queries.md).

**Desktop/CSV:** If the user uploads a CSV directly (without going through QuickBooks export), map columns: payee name, amount, date, payment method, EIN/SSN status.

### 2. Aggregate by payee

Combine across sources and sum payments by individual or business entity. Deduplicate by name (watch for "John Smith" vs "John A. Smith" — flag likely duplicates for human review rather than auto-merging).

### 3. Apply the USD 600 threshold

- **Flag for 1099-NEC:** any payee paid ≥ USD 600 for services (contractors, freelancers, consultants)
- **Flag for 1099-MISC:** any payee paid ≥ USD 600 for rent, attorney fees, prizes/awards
- **Near-threshold alert:** flag payees paid USD 400–USD 599 — close to the threshold, accountant may want to verify

Corporations (Inc., Corp., LLC taxed as C or S corp) generally do not need a 1099-NEC — note this but flag for accountant confirmation.

### 4. Check W-9 status

For each flagged payee, note whether a W-9 / EIN is on file in the ledger. Mark as:
- ✅ W-9 on file (EIN/SSN recorded in the ledger's vendor or contact record)
- ⚠️ Missing — W-9 not on file; must collect before filing
- ❓ Unknown — cannot determine from available data

### 5. Deliver the 1099 prep package

The full section-by-section structure is in
[reference/output-formats.md](reference/output-formats.md).

The parts that carry the most weight: the **missing-W-9 action list**, because those block
filing and the deadline is January 31, and the **payment processor note**, because a
contractor paid only through PayPal or Stripe may already be getting a 1099-K and the
accountant has to decide whether a 1099-NEC is also needed.

---

## Guardrails

- **Name the tax year in every output.** The brackets, wage base, and due dates in
  [reference/calculation-assumptions.md](reference/calculation-assumptions.md) are
  **2025 figures**. Preparing a different year: say so loudly before showing any number,
  then cite current figures from IRS.gov or ask the owner. **Never invent a bracket,
  a wage base, or a due date.**
- **Not tax advice.** Open every deliverable with this: "Prepared for review by your accountant — not tax advice." Include it in the document header, not just in chat.
- **State every assumption.** If you assumed a 22% bracket, say so. If you excluded state taxes, say so. The accountant will adjust; give them the levers.
- **Don't merge payees automatically.** Flag likely duplicates for human review.
- **Don't file anything.** The output is prep material. Filing is out of scope.
- **Corporation exemption is a judgment call.** Note it; don't auto-exclude.
- **Never reproduce a contractor's SSN or a full bank or card number** in the packet, the chat, or a rendered page. A business EIN on a 1099 is the one designed exception (`../../shared/personal-data.md`).

## More sources

- **Gusto** — payroll actually run: wages, withholdings, and contractor payments. This deepens both modes — quarterly estimates stop guessing at payroll figures, and 1099 prep can reconcile contractor payments against what Gusto already filed. When Gusto shows a 1099 was already issued for a payee, flag it rather than double-preparing.
- **Xero** — P&L for the quarterly path; bills and payments by contact for the payee list; and, for a US organisation, a 1099 report summary that is the expected output of Path 2 in one read. Queries in `reference/connector-queries.md`.
- **Ramp, Expensify** — card spend and expense detail for the deduction side of the quarterly estimate, and vendor payment detail that helps confirm the 1099 list is complete. Expensify's receipt filter finds the expenses that will not survive substantiation, which is the flag an accountant most wants before filing.
- **MYOB** — P&L only, for MYOB shops. Read-only, three financial years of history, **and no contractor or vendor payee detail** — so it feeds the quarterly estimate and plays no part in 1099 prep.

Same tax math, same accountant packet. More sources, fewer assumptions to state.

## Output

**Deliver the estimate or 1099 package per the owner's stored output preference — never default to a markdown file.** Check the `## Business context` block's `Output preference` (shared style guide rule, `../../shared/artifact-style.md`):

- **Visual artifact (the default):** render the summary as an HTML page in the house style — the estimate or 1099 count as the lead stat tile, the assumptions table, missing W-9s as rows with a pill each, and the deadline up top. Open with the not-tax-advice line. The accountant documents themselves keep the structure in `reference/output-formats.md`.
- **docx / md / notion / canva preference:** deliver the same content in that form — a DOCX or markdown file, a Notion page created via the connector (named destination, never overwriting), or a Canva Doc created via the Canva connector (a new design each run, named with the date; tables become lists); fall back to the visual artifact if Notion or Canva is not connected — and say that is why.
- **Best for skill:** use the visual artifact — this output is a status page over accountant-bound documents.

## After the packet

The estimate or the 1099 package is in the accountant's hands, assumptions stated. The natural next step is "close the month" — `/close-month` keeps the next estimate running on reconciled numbers instead of the raw register. Also nearby: "cash forecast" (`cash-flow-snapshot`) to confirm the payment clears on its due date, and "who owes me money" (`invoice-chase`) if collections need to cover it. Offer at most three, and skip any offer the owner already declined this session.

## Reference files

- [reference/calculation-assumptions.md](reference/calculation-assumptions.md) — full tax math, 2025 bracket table, SE tax walkthrough, YTD-vs-annualized, missed quarters
- [reference/output-formats.md](reference/output-formats.md) — document structure for both the quarterly summary and the 1099 package
- [reference/connector-queries.md](reference/connector-queries.md) — how to pull data from each ledger (MYOB, NetSuite, QuickBooks, Xero, Zoho Books), PayPal, Square, and Stripe, including the vendor-level fallback
- [reference/gotchas.md](reference/gotchas.md) — Good / Bad patterns for common failure modes
- [reference/examples/quarterly-estimate.md](reference/examples/quarterly-estimate.md) — worked quarterly estimate example
- [reference/examples/year-end-1099.md](reference/examples/year-end-1099.md) — worked year-end 1099 prep example

## Using a tool that isn't listed

The connectors named in this skill are the tested paths, not a wall. If the owner wants this flow to use a tool that isn't connected or listed, offer `build-connector` — it checks the connector directory first and connects through Zapier otherwise, never hand-building against a raw API. Once the connection exists, the tool joins this skill like any other optional connector, under the same approval gates.
