# Example: Refund request — PayPal transaction found

**Scenario:** A customer emails saying their product arrived damaged and they want a full refund. The owner forwards the email and says "answer this customer."

---

## Customer email (forwarded)

> **Subject:** Damaged product — need refund
>
> Hi, I ordered a cutting board set last month and it arrived cracked. I'd like a full refund please. My order number is PP-3847-XXXX.
>
> — Sarah M.

---

## Step 2 — PayPal lookup result

Found 1 transaction matching sarah.m@email.com:

- **Transaction ID:** PP-3847-XXXX
- **Amount:** USD 64.00
- **Date:** 2026-03-28
- **Status:** Completed
- **Refund issued:** No

---

## Step 3 — HubSpot lookup result

Contact found: Sarah M. (sarah.m@email.com)
- Lifecycle stage: Customer
- Prior orders: 2
- Notes: "Returning customer — sent holiday promo Dec 2025."

---

## Step 4 — Draft reply (presented to owner for review)

> **Subject:** Re: Damaged product — need refund
>
> Hi Sarah,
>
> So sorry to hear your cutting board set arrived cracked — that's definitely not okay. I've pulled up your order and I'm issuing a full refund of USD 64.00. You should see it back on your original payment method within 3–5 business days.
>
> Thanks for letting me know, and I appreciate your patience. Really sorry about this.
>
> [Owner name]

---

## Step 5 — Owner approves draft (no edits)

---

## Step 6 — Refund approval prompt

> *"Issue refund of USD 64.00 to Sarah M. (sarah.m@email.com) for transaction PP-3847-XXXX? Reply Y to proceed."*

Owner replies: **Y**

→ Refund issued via PayPal.

---

## Step 7 — Send + HubSpot note

Reply sent via Gmail.

HubSpot note logged on Sarah M.'s contact:
> "Ticket Deflector — 2026-04-23: Customer reported damaged product. Full refund of USD 64.00 issued via PayPal (PP-3847-XXXX). Reply sent via email."

---

## Step 8 — Report

> Reply sent to Sarah M. · Refund of USD 64.00 issued (PP-3847-XXXX) · HubSpot note logged.
